---
title: Choosing the right model
url: https://platform.claude.com/docs/en/about-claude/models/choosing-a-model
description: Choosing a Claude model means balancing capabilities, speed, and cost. This guide covers the questions to ask, two ways to pick a starting model, and how to test the choice.
---

## Establish key criteria

Before you choose a Claude model, weigh these factors:

* **Capabilities:** Which features and capabilities does your application need?
* **Speed:** How quickly does the model need to respond in your application? [Fast mode](https://platform.claude.com/docs/en/build-with-claude/fast-mode) delivers up to 2.5x higher output speed at premium pricing on [supported models](https://platform.claude.com/docs/en/build-with-claude/fast-mode#supported-models).
* **Cost:** What’s your budget for both development and production usage?

[Several Claude models](https://platform.claude.com/docs/en/build-with-claude/effort#feature-availability) support an [effort](https://platform.claude.com/docs/en/build-with-claude/effort) parameter that trades intelligence for speed and cost. Tuning effort often works better than switching models. Start at your model’s [recommended effort level](https://platform.claude.com/docs/en/build-with-claude/effort#recommended-effort-levels), then adjust it based on your evals.

***

## Choose the best model to start with

There are two general approaches you can use to start testing which Claude model best works for your needs.

### Option 1: Start efficiency-first

For many applications, starting with a faster, more cost-effective model such as Claude Haiku 5.5 can be the optimal approach:

1. Start implementation with Claude Haiku 5.5.
2. Test your use case thoroughly.
3. Evaluate if performance meets your requirements.
4. Upgrade only if necessary for specific capability gaps.

This approach allows for quick iteration and lower development costs, and is often sufficient for many common applications. This approach is best for:

* Initial prototyping and development
* Applications with tight latency requirements
* Cost-sensitive implementations
* High-volume, straightforward tasks

### Option 2: Start capability-first

For complex tasks where intelligence matters most, start with a highly capable model, then optimize for efficiency:

1. Implement with Claude Opus 5.6.
2. Optimize your prompts with the guidance in [Prompting Claude Opus 5.6](https://platform.claude.com/docs/en/build-with-claude/prompt-engineering/prompting-claude-opus-5-6).
3. Evaluate if performance meets your requirements.
4. As you refine your workflow, try a lower [effort](https://platform.claude.com/docs/en/build-with-claude/effort) level or a more efficient model.
5. If your evals at `xhigh` or `max` effort still fall short on demanding reasoning or long-horizon agentic work, move to [Claude Fable 5.2](https://platform.claude.com/docs/en/models/fable-5-2/overview).

This approach is best for:

* Complex reasoning tasks
* Scientific or mathematical applications
* Tasks requiring nuanced understanding
* Applications where accuracy outweighs cost considerations
* Advanced coding and high-autonomy agentic work

The following models suit this approach:

* **Claude Opus 5.6** (`claude-opus-5-6`) is built for long-running agentic coding and knowledge work.
* **Claude Fable 5.2** (`claude-fable-5-2`) is Anthropic’s most capable model open to all customers. It’s built for demanding reasoning and long-horizon agentic work.
* **Claude Mythos 5.2** (`claude-mythos-5-2`) has the same capabilities as Claude Fable 5.2. It’s available only to organizations verified through Anthropic’s verification programs, such as the [Cyber Verification Program](https://support.claude.com/en/articles/14604842).

All three models have [adaptive thinking](https://platform.claude.com/docs/en/build-with-claude/thinking) always on. For their context windows, output limits, and prices, see the [All models](https://platform.claude.com/docs/en/models/overview#all-models) table.

Before you move existing code to one of these models, check [Migration guides](https://platform.claude.com/docs/en/about-claude/models/migration-guide) for its breaking changes. If your organization has a zero data retention (ZDR) arrangement, check the model’s [data retention requirements](https://platform.claude.com/docs/en/manage-claude/api-and-data-retention#model-specific-data-retention-requirements) before you use it.

## Model selection matrix

Most workloads start with Claude Opus 5.6.

| When you need... | Consider starting with... | Example use cases |
| ----- | ----- | ----- |
| The highest available capability | Claude Fable 5.2 | Agent sessions that run for hours, multistep deep research, analysis carried through to a finished document, spreadsheet, or deck |
| Complex agentic coding and enterprise work | Claude Opus 5.6 | Multihour autonomous coding agents, large-scale refactoring, complex systems engineering, vision-heavy workflows, computer use |
| Speed and capability for well-scoped coding, agent, and enterprise workloads | Claude Sonnet 5.6 | Bug fixes, targeted code generation, data analysis, content creation, visual understanding, agentic tool use |
| The lowest latency and price | Claude Haiku 5.5 | Real-time applications, high-volume intelligent processing, cost-sensitive deployments needing strong reasoning, subagent tasks |

***

## Decide whether to upgrade or change models

To decide whether to upgrade or change models:

1. [Create benchmark tests](https://platform.claude.com/docs/en/test-and-evaluate/develop-tests) specific to your use case. Having a good evaluation set is the most important step in the process.

2. Test with your actual prompts and data.

3. Compare performance across models for:

   * Accuracy of responses
   * Response quality
   * Handling of edge cases

4. Weigh performance and cost tradeoffs.

## Combine models

Multimodel strategies pair a lower-cost model with a frontier model so that most tokens are billed at the lower rate. The two common patterns are an executor that escalates hard decisions to an advisor, and an orchestrator that delegates bulk work to lower-cost workers. See [Optimizing for cost and intelligence](https://platform.claude.com/docs/en/about-claude/models/optimizing-for-cost-and-intelligence) for both strategies, measured examples, and implementation options.

## Next steps

<CardGroup cols={2}>
  <Card title="Model comparison chart" icon="settings" href="https://platform.claude.com/docs/en/models/overview">
    See detailed specifications and pricing for the latest Claude models
  </Card>

  <Card title="What’s new in Claude Fable 5.2" icon="sparkle" href="https://platform.claude.com/docs/en/models/fable-5-2/whats-new-fable-5-2">
    The latest Fable model: breaking changes, feature support, and pricing
  </Card>

  <Card title="What’s new in Claude Opus 5.6" icon="sparkle" href="https://platform.claude.com/docs/en/models/opus-5-6/whats-new-opus-5-6">
    The latest Opus model: breaking changes, behavior differences, and feature support
  </Card>

  <Card title="What’s new in Claude Sonnet 5.6" icon="sparkle" href="https://platform.claude.com/docs/en/models/sonnet-5-6/whats-new-sonnet-5-6">
    The latest Sonnet model: breaking changes, behavior differences, and feature support
  </Card>

  <Card title="What’s new in Claude Haiku 5.5" icon="sparkle" href="https://platform.claude.com/docs/en/models/haiku-5-5/whats-new-haiku-5-5">
    The latest Haiku model: breaking changes, new features, and behavior differences
  </Card>

  <Card title="Start building" icon="code" href="https://platform.claude.com/docs/en/get-started">
    Get started with your first API call
  </Card>
</CardGroup>