---
title: Migration guides
url: https://platform.claude.com/docs/en/about-claude/models/migration-guide
description: Guides for migrating to the latest Claude models from previous Claude versions
---

* [Claude Fable 5.2 and Claude Mythos 5.2 migration guide](https://platform.claude.com/docs/en/models/fable-5-2/migration-guide)
* [Claude Opus 5.6 migration guide](https://platform.claude.com/docs/en/models/opus-5-6/migration-guide)
* [Claude Sonnet 5.6 migration guide](https://platform.claude.com/docs/en/models/sonnet-5-6/migration-guide)
* [Claude Haiku 5.5 migration guide](https://platform.claude.com/docs/en/models/haiku-5-5/migration-guide)

## Get help

* Check the [API overview](https://platform.claude.com/docs/en/api/overview) for detailed specifications.
* Review [Models overview](https://platform.claude.com/docs/en/models/overview) for performance comparisons.
* Review [Claude Platform release notes](https://platform.claude.com/docs/en/release-notes/overview) for API updates.
* Contact support if you encounter any issues during migration.