---
title: Optimizing for cost and intelligence
url: https://platform.claude.com/docs/en/about-claude/models/optimizing-for-cost-and-intelligence
description: Balance cost and intelligence on the Claude Platform, with measured results for prompt caching, effort, model choice, output caps, and multimodel strategies.
---

The most capable model can be too expensive at scale, and the least expensive model can fall short on quality. The Claude Platform gives you direct control over that tradeoff. You choose the model, the effort level, and the architecture for each request, which lets you place a workload almost anywhere on the cost-to-intelligence frontier.

Cost and intelligence are usually pictured as a frontier where one buys the other. The first group of levers on this page moves a workload toward that frontier by cutting cost without touching quality; only the second group moves along it:

<Frame>
  ![Schematic of the cost-to-intelligence frontier: one arrow cuts spend at the same quality, the other trades quality for cost](https://platform.claude.com/docs/images/cost-intel/frontier.svg)
</Frame>

The levers come in two kinds:

* **Free wins** cut spend without touching quality: prompt caching, token hygiene, a prompt audit against the model you are running, and [batch processing](https://platform.claude.com/docs/en/build-with-claude/batch-processing) at 50% off for work that can wait up to 24 hours.
* **Tradeoffs** exchange cost for intelligence: model choice, effort, output caps and session budgets, an elapsed-time clock, and multimodel architectures.

A [workspace spend limit](https://platform.claude.com/docs/en/api/rate-limits#setting-lower-limits-for-workspaces) is the backstop for both kinds of lever: see [Set budgets and output caps](https://platform.claude.com/docs/en/about-claude/models/optimizing-for-cost-and-intelligence#set-budgets-and-output-caps).

Each lever comes with measured results and the rule for when it pays. In Anthropic’s measurements, prompt caching was usually the largest lever. The multimodel levers are narrower; a second model was measured in two shapes, an advisor and an orchestrator.

From lowest to highest cost and capability, the newest models measured here are Claude Haiku 5.5, Claude Sonnet 5.5, Claude Opus 5.5, and Claude Fable 5.2 (the frontier model). A model newer than these can raise or lower your cost per task, so [test the upgrade](https://platform.claude.com/docs/en/about-claude/models/optimizing-for-cost-and-intelligence#upgrade-the-model) before you switch.

## Start here

Match your situation to a row.

| Your situation | Do this | Where |
| ----- | ----- | ----- |
| Any workload, any model | Turn on prompt caching and trim unneeded tokens; both are free | [Cache repeated context](https://platform.claude.com/docs/en/about-claude/models/optimizing-for-cost-and-intelligence#cache-repeated-context) · [Trim tokens](https://platform.claude.com/docs/en/about-claude/models/optimizing-for-cost-and-intelligence#trim-input-and-context-tokens) |
| A person waits between turns | Count the gaps between your requests, then pick the cache duration from the table in that section | [Pick the cache duration](https://platform.claude.com/docs/en/about-claude/models/optimizing-for-cost-and-intelligence#pick-the-cache-duration) |
| Costs are too high; quality is fine | Try lower effort on the model you use now | [Tune effort](https://platform.claude.com/docs/en/about-claude/models/optimizing-for-cost-and-intelligence#tune-effort) |
| Your model has a newer version | Test the upgrade on your own tasks: in Anthropic’s coding tests, most upgrades cost less per solved task | [Upgrade the model](https://platform.claude.com/docs/en/about-claude/models/optimizing-for-cost-and-intelligence#upgrade-the-model) |
| You are choosing or switching models | Compare on cost per completed task, not per token | [Compare models](https://platform.claude.com/docs/en/about-claude/models/optimizing-for-cost-and-intelligence#compare-models-on-cost-per-task) |
| High-volume work with outputs you can check | Try Claude Haiku 5.5 first | [Compare models](https://platform.claude.com/docs/en/about-claude/models/optimizing-for-cost-and-intelligence#compare-models-on-cost-per-task) |
| Quality isn’t good enough | If you lowered effort, restore it; otherwise try the next tier up at its default effort | [Tune effort](https://platform.claude.com/docs/en/about-claude/models/optimizing-for-cost-and-intelligence#tune-effort) · [Compare models](https://platform.claude.com/docs/en/about-claude/models/optimizing-for-cost-and-intelligence#compare-models-on-cost-per-task) |
| Attempts end with `stop_reason: max_tokens` | Raise `max_tokens` to 64,000: in Anthropic’s tests only 7 of about 18,000 turns were longer, and cost per solved task did not rise | [Set budgets](https://platform.claude.com/docs/en/about-claude/models/optimizing-for-cost-and-intelligence#set-budgets-and-output-caps) |
| You can check outputs (tests, a verifier) | Run at `low` effort and re-run failures at `high`: in Anthropic’s tests, about 40% lower cost than everything at `high`, at the same pass rate | [Re-run failures](https://platform.claude.com/docs/en/about-claude/models/optimizing-for-cost-and-intelligence#re-run-failures-at-higher-effort) |
| Agent loops with a few very costly runs | Set a Claude Managed Agents session budget and a workspace spend limit | [Set budgets](https://platform.claude.com/docs/en/about-claude/models/optimizing-for-cost-and-intelligence#set-budgets-and-output-caps) |
| You want agent runs to finish sooner | Tell the model time matters and show it the elapsed time: 7% to 47% less time in Anthropic’s tests, for a few points of score | [Show the model elapsed time](https://platform.claude.com/docs/en/about-claude/models/optimizing-for-cost-and-intelligence#show-the-model-elapsed-time) |
| A lower-cost model stalls only on hard decisions | Try an advisor. It can help only when your model consults it; first price its model alone at low effort and measure the consult rate | [Advisor strategy](https://platform.claude.com/docs/en/about-claude/models/optimizing-for-cost-and-intelligence#advisor-strategy-escalate-hard-decisions) |
| The work exceeds one context window | Split the work and hand the parts to lower-cost models | [Orchestrator strategy](https://platform.claude.com/docs/en/about-claude/models/optimizing-for-cost-and-intelligence#orchestrator-strategy-delegate-bulk-work) |

These results are Anthropic-internal ([Benchmarks referenced](https://platform.claude.com/docs/en/about-claude/models/optimizing-for-cost-and-intelligence#refs)) and directional, not guarantees, so measure on your own workload with the [four-step method](https://platform.claude.com/docs/en/about-claude/models/optimizing-for-cost-and-intelligence#measure-on-your-own-workload).

## Cut spend without losing quality

Prompt caching, token hygiene, batch processing, and a prompt audit against your current model all lower what you pay without lowering output quality. Two caveats apply: batch processing trades latency for its discount, and context editing, a token-hygiene lever, cost more than it saved on the short run measured in this section and changed nothing on the long one.

### Cache repeated context

#### Why caching comes first

Turn on [prompt caching](https://platform.claude.com/docs/en/build-with-claude/prompt-caching) before any other lever, because by default every turn of an agentic task resends the entire growing conversation: system prompt, tool definitions, and every prior turn.

* A 40-turn task sends its first turn 40 times, so task cost grows with roughly the square of turn count.
* Caching does not stop the resending, but each resend costs a tenth as much or less and processes faster.
* The prefix is billed at the [cache-read rate](https://platform.claude.com/docs/en/build-with-claude/prompt-caching#pricing) instead of the input price, and each turn pays the 1.25x cache-write rate only for what is new.

[Message threads](https://platform.claude.com/docs/en/build-with-claude/message-threads), in beta, stop the resending while a thread lasts. They lower time to first token, not cost: the model still reads the whole conversation, so keep `cache_control` on every request. Threads don’t support compaction on demand or most context editing. On the Claude API, Claude Platform on AWS, and Claude in Microsoft Foundry, they accept one form of threshold compaction (see [Features that threads don’t support](https://platform.claude.com/docs/en/build-with-claude/message-threads#unsupported)).

**What good looks like.**

* Over a full day of real traffic, agent loops read a median 84% of their input from the cache, and the top 10% of them, coding or not, read 94% or more<sup>[17](https://platform.claude.com/docs/en/about-claude/models/optimizing-for-cost-and-intelligence#refs)</sup>.
* Deep in a task, a well-built loop pays full price on under 1% of its input.
* Below about 80%, look for something breaking the cache (see [What breaks the cache](https://platform.claude.com/docs/en/about-claude/models/optimizing-for-cost-and-intelligence#what-breaks-the-cache)).

Anthropic priced the DeepResearch Bench II<sup>[7](https://platform.claude.com/docs/en/about-claude/models/optimizing-for-cost-and-intelligence#refs)</sup> runs with and without the cache discount:

<Frame>
  ![Chart, DeepResearch Bench II: caching cuts Fable 5.1 from $40.58 USD to $5.64 USD a task; Sonnet 5.5, $5.13 USD to $1.05 USD](https://platform.claude.com/docs/images/cost-intel/caching-repriced.svg)
</Frame>

The cache’s default lifetime is 5 minutes and an agent loop’s turns are seconds apart, so the discount applies to most tokens on every turn. The caching chart’s runs read 89% to 93% of their input tokens from the cache.

Pricing other runs’ recorded token counts the same way, each model at its default effort, gives the average token cost per task without caching:

| Benchmark | Model | Without caching |
| ----- | ----- | ----- |
| SWE-bench Pro<sup>[3](https://platform.claude.com/docs/en/about-claude/models/optimizing-for-cost-and-intelligence#refs)</sup> | Claude Opus 5.5 | 3.3 times the cost with caching |
| SWE-bench Pro | Claude Sonnet 5.5 | 3.1 times the cost with caching |
| Claude Managed Agents task set<sup>[25](https://platform.claude.com/docs/en/about-claude/models/optimizing-for-cost-and-intelligence#refs)</sup>, whose sessions are short | Claude Haiku 5.5 | 1.7 times the cost with caching |
| A small agent that triages bug reports ([Trim input and context tokens](https://platform.claude.com/docs/en/about-claude/models/optimizing-for-cost-and-intelligence#trim-input-and-context-tokens))<sup>[16](https://platform.claude.com/docs/en/about-claude/models/optimizing-for-cost-and-intelligence#refs)</sup> | Claude Sonnet 5.5 | 7.3 times the cost with caching |

The saving varies with how many turns a task takes, because shorter loops re-read less.

<Note>
  With Claude Haiku 5.5 on the Messages API, [compact a long conversation](https://platform.claude.com/docs/en/about-claude/models/optimizing-for-cost-and-intelligence#manage-the-context-lifecycle) between tasks, before its prompt passes 100,000 tokens. Past that, every token of the request costs 5 times as much, output included. Cache reads and writes count toward the 100,000 (see [Long context pricing](https://platform.claude.com/docs/en/about-claude/pricing#long-context-pricing)).

  If you use [compaction at a token threshold](https://platform.claude.com/docs/en/build-with-claude/compaction-threshold#parameters) instead, set its `trigger` a little below 100,000 minus your prompt’s largest growth between requests (the default is 150,000). In Anthropic’s test with 10,000-token turns, a trigger of 90,000 cost 70% less per request than the default<sup>[18](https://platform.claude.com/docs/en/about-claude/models/optimizing-for-cost-and-intelligence#refs)</sup>.
</Note>

#### Pick the cache duration

If your loop waits on a person between turns, use the [1-hour cache duration](https://platform.claude.com/docs/en/build-with-claude/prompt-caching#1-hour-cache-duration) once about 1 turn in 20 follows a pause between 5 minutes and an hour and few gaps run over an hour. On Claude Fable 5.2, Claude Fable 5.1, Claude Opus 5.5, and Claude Sonnet 5.5, keeping the 5-minute cache warm can cost less.

The 1-hour duration costs more to write (2x the input price instead of 1.25x). A miss on either duration bills the whole prefix at the write price instead of the read price.

Choose the cache duration when a conversation starts. In Anthropic’s test, the first turn added at 1 hour to a conversation cached at 5 minutes wrote the whole prompt again, once: $0.80 USD at 100,000 tokens on Claude Opus 5.5, compared with $0.02 USD of input for a turn that read the cache<sup>[16](https://platform.claude.com/docs/en/about-claude/models/optimizing-for-cost-and-intelligence#refs)</sup>.

Anthropic measured a small agent that triages bug reports ([Trim input and context tokens](https://platform.claude.com/docs/en/about-claude/models/optimizing-for-cost-and-intelligence#trim-input-and-context-tokens)) with pauses inserted before some turns to simulate a person’s delay<sup>[16](https://platform.claude.com/docs/en/about-claude/models/optimizing-for-cost-and-intelligence#refs)</sup>. Accuracy stayed within run-to-run noise at every setting measured. Anthropic also measured extra requests that keep the 5-minute cache warm (keep-alive requests).

To decide, count the gaps between consecutive requests in a conversation, and find your row in the following table. A row that names your model takes precedence over a row with “Any” in the Model column:

| Your gaps between requests | Model | Use |
| ----- | ----- | ----- |
| Turns arrive seconds apart | Any | 5-minute default |
| About 1 gap in 20 or more falls between 5 minutes and an hour, and few gaps run over an hour | Any | 1-hour duration |
| Gaps over an hour are common: about 60% or more of your pauses longer than 5 minutes also run past an hour | Any | 5-minute default |
| Only 1 or 2 gaps in 20 fall between 5 minutes and an hour, and none lasts more than about half an hour | Claude Opus 5.5 and Claude Sonnet 5.5 | 5-minute cache kept warm, instead of the 1-hour duration |
| A pause of more than 5 minutes comes before every turn, and few pauses run over an hour | Claude Opus 5.5 and Claude Sonnet 5.5 | 1-hour duration |
| Pauses run for minutes | Claude Fable 5.1 and Claude Fable 5.2 | 5-minute cache kept warm, instead of the 1-hour duration |
| Pauses run toward an hour, and few run over an hour | Claude Fable 5.1 and Claude Fable 5.2 | 1-hour duration |

On Claude Haiku 5.5, use the “Any” rows: it reads the cache at the standard 0.1x the input price, twice the 0.05x of Claude Opus 5.5 and Claude Sonnet 5.5, so by list prices each keep-alive request costs twice as much, relative to the input price, as on those two models. A `max_tokens: 0` request refreshed its cache in a separate test (reference 16).

**Why, row by row.**

* **Any model.**

  * **Turns arrive seconds apart.** No pauses: the default cost about 19% less than the 1-hour setting on Claude Sonnet 5.5, about 15% to 18% less on Claude Opus 5.5.
  * **About 1 gap in 20 or more.** The break-even, worked out from token counts, is about 1 turn in 30 on Claude Sonnet 5.5 and Claude Opus 5.5.
  * **Gaps over an hour are common.** On any model, a gap over an hour expires both durations, and the 1-hour setting then re-writes the prefix at its higher write price.

* **Claude Opus 5.5 and Claude Sonnet 5.5**, whose cache reads cost 0.05x the input price.

  * **Only 1 or 2 gaps in 20.** At default effort, keep-alive requests cost 8% to 13% less than the 1-hour duration on Claude Opus 5.5, 8% to 16% less on Claude Sonnet 5.5.
  * **A pause comes before every turn.** On Claude Opus 5.5 and Claude Sonnet 5.5, keep-alive requests cost a few percent more than the 1-hour duration at 6-minute pauses and over 50% more at 45-minute pauses.

* **Claude Fable 5.1 and Claude Fable 5.2**, whose [cache reads](https://platform.claude.com/docs/en/about-claude/pricing#prompt-caching) cost 0.025x the input price.

  * **Pauses run for minutes.** On Claude Fable 5.2, keep-alive requests<sup>[19](https://platform.claude.com/docs/en/about-claude/models/optimizing-for-cost-and-intelligence#refs)</sup> cost about 4.5% to 19% less than the 1-hour cache, with 10% of turns paused and with a 6-minute pause before every turn.
  * **Pauses run toward an hour.** On Claude Fable 5.2, only with a 45-minute pause before every turn did the 1-hour cache win, by about $0.12 USD<sup>[19](https://platform.claude.com/docs/en/about-claude/models/optimizing-for-cost-and-intelligence#refs)</sup> on a session of 5 bug reports.

The following chart plots cost per session against the share of paused turns on Claude Sonnet 5.5:

<Frame>
  ![Line chart: cost per triage session by share of turns after a pause; the 1-hour cache is cheaper past about 1 turn in 30](https://platform.claude.com/docs/images/cost-intel/cache-ttl-sonnet-5-5.svg)
</Frame>

The following chart adds the 5-minute cache kept warm by keep-alive requests, on Claude Fable 5.1, Claude Opus 5.5, and Claude Sonnet 5.5:

<Frame>
  ![Cost charts: keep-alive beats the 1-hour cache on Fable 5.1 where plotted; on Opus 5.5 and Sonnet 5.5 only if few turns pause](https://platform.claude.com/docs/images/cost-intel/cache-keepalive-sonnet-5-5.svg)
</Frame>

**What to know.**

* The 1-in-20 rule leaves a margin over the break-even of about 1 turn in 30. At 1 turn in 20 the 5-minute and the 1-hour setting cost about the same on Claude Sonnet 5.5, within run-to-run variation; at 1 turn in 10 the 5-minute setting cost 54% more (reference 16).
* On models other than Claude Sonnet 5.5 and Claude Opus 5.5, prices put the break-even in the same range. Every current model uses the same cache-write multipliers, and a [cache read](https://platform.claude.com/docs/en/about-claude/pricing#prompt-caching) costs at most a tenth of the input price.
* The Claude Opus 5.5 and Claude Sonnet 5.5 keep-alive figures come from requests sent with `max_tokens: 1`. A `max_tokens: 0` request also refreshed an existing cache entry on Claude Fable 5.1, Claude Opus 5.5, Claude Sonnet 5.5, and Claude Haiku 5.5 (reference 16).

To keep the cache warm:

1. Take the previous request, set `max_tokens` to 0, and drop `stream` if it was set. Do not change a byte of the prefix.
2. Re-send the request’s headers with its body. Without the original request’s `anthropic-beta` header, the beta-gated fields in the replayed body are rejected.
3. Send it within 4 minutes of the previous request’s start, and every 4 minutes after that, until the next turn arrives or the session ends. Count from the request’s start, because the [cache’s 5-minute lifetime](https://platform.claude.com/docs/en/build-with-claude/prompt-caching#how-prompt-caching-works) runs from there.

That is the [pre-warming request](https://platform.claude.com/docs/en/build-with-claude/prompt-caching#pre-warming-the-cache): it refreshes the cache’s lifetime, returns no output, and costs little more than the cache read. Once the cache has expired, the next request, keep-alive or not, re-writes the prefix at the cache write price<sup>[16](https://platform.claude.com/docs/en/about-claude/models/optimizing-for-cost-and-intelligence#refs)</sup>.

A `max_tokens: 0` request is rejected in the following cases:

* The request sets `thinking.type: "enabled"` (the default adaptive thinking on Claude Fable 5.1 and Claude Fable 5.2 is fine), structured outputs, or a forced tool choice ([its limitations](https://platform.claude.com/docs/en/build-with-claude/prompt-caching#limitations)). On those workloads, buy the 1-hour duration instead.
* The request carries the top-level `compaction` parameter, so don’t re-send a compaction request from [compaction on demand](https://platform.claude.com/docs/en/build-with-claude/compaction-on-demand) as a keep-alive request.

<CodeGroup exclude="shell:CLI, python, typescript, csharp, go, java, php, ruby">
  ```bash cURL
  # Drop stream, because a max_tokens: 0 request cannot stream.
  # Send the same headers as the original request, including any anthropic-beta header.
  jq '.max_tokens = 0 | del(.stream)' last_request.json | \
    curl https://api.anthropic.com/v1/messages \
      -H "x-api-key: $ANTHROPIC_API_KEY" \
      -H "anthropic-version: 2026-10-21" \
      -H "content-type: application/json" \
      --data-binary @-
  ```
</CodeGroup>

#### Turn on caching

Setup takes little work. [Automatic caching](https://platform.claude.com/docs/en/build-with-claude/prompt-caching#automatic-caching) places breakpoints for you; otherwise, the [Claude API skill](https://platform.claude.com/docs/en/agents-and-tools/agent-skills/claude-api-skill) that ships with Claude Code can add caching to an existing integration from one prompt:

Let Claude Code add caching for you

```text
/claude-api add prompt caching to this integration
```

On the code that produced these measurements, the skill put one breakpoint on the system block and one on each of the two most recent user turns; [Explicit cache breakpoints](https://platform.claude.com/docs/en/build-with-claude/prompt-caching#explicit-cache-breakpoints) explains where to place them.

#### What breaks the cache

Put per-request text, such as a status line, at the end of the newest user turn, after the last cache breakpoint. On later requests, leave each earlier turn as you sent it, with its old status line still in it. Make cache-invalidating changes at a natural break, such as the first request after a compaction. On [models that run the prefix check](https://platform.claude.com/docs/en/build-with-claude/preserved-thinking/prefix-checks#enforcement), a request that edits the system prompt or `tools` can get a [400 error](https://platform.claude.com/docs/en/api/errors#thinking-block-conversation-mismatch) even at such a break. Send those changes in `messages` instead, where your platform supports it (see [Change tools or instructions without failing the prefix check](https://platform.claude.com/docs/en/build-with-claude/preserved-thinking/change-tools-or-instructions)). The cache is a byte-exact prefix match over the request in order (tools, then system prompt, then messages), so a change anywhere invalidates everything after it.

When something must change mid-conversation, send it in the form that keeps the cache, where the model supports it. Anthropic tested each change both ways on Claude Fable 5.1, Claude Opus 5.5, and Claude Sonnet 5.5, on a cached conversation of about 100,000 tokens that held the model’s first reply with its thinking. Editing the system prompt cost about 25 to 50 times what the same text cost as a mid-conversation system message. Changing effort at the top level cost 20 to 40 times what changing it in a message cost<sup>[18](https://platform.claude.com/docs/en/about-claude/models/optimizing-for-cost-and-intelligence#refs)</sup>:

<Frame>
  ![Bar chart: system prompt edit up to $1.26 USD, top-level effort change up to $1.02 USD, either in a message up to $0.026 USD](https://platform.claude.com/docs/images/cost-intel/cache-break-cost.svg)
</Frame>

When a change invalidates the cache, the part of the prefix it affects is written again instead of read. A write to the 5-minute cache costs 1.25x the input price, and a cache read costs a small fraction of the input price. At list prices, that write costs 50 times a read on Claude Fable 5.2, Claude Mythos 5.2, Claude Fable 5.1, and Claude Mythos 5.1, where a cache read costs 0.025x the input price. That write costs 25 times a read on Claude Opus 5.5 and Claude Sonnet 5.5 (0.05x), and 12.5 times on Claude Haiku 5.5 (0.1x). The chart’s figures are from the Messages API.

In a separate Anthropic test on Claude Opus 5.5 and Claude Fable 5.2, requests that edited the system prompt or `tools` and sent earlier thinking blocks back still got the 400 error. They got it even as the first request after a compaction at a token threshold<sup>[18](https://platform.claude.com/docs/en/about-claude/models/optimizing-for-cost-and-intelligence#refs)</sup>.

**What to do.**

* Put nothing that changes per request, such as a timestamp or a queue position, ahead of the stable prefix: it turns every request into a full cache write. In Anthropic’s test, a 25-token status line at the front of the system prompt made each request write the whole conversation; moved to the end of the newest user turn, it left the cache read intact<sup>[18](https://platform.claude.com/docs/en/about-claude/models/optimizing-for-cost-and-intelligence#refs)</sup>.
* The [prompt caching](https://platform.claude.com/docs/en/build-with-claude/prompt-caching#what-invalidates-the-cache) page lists the changes that invalidate the cache, such as a change to [`effort`](https://platform.claude.com/docs/en/build-with-claude/effort), the thinking configuration, the [`speed`](https://platform.claude.com/docs/en/build-with-claude/fast-mode) setting, the system prompt, or a tool definition. Changing the output format invalidates the cache for that conversation (see [structured outputs](https://platform.claude.com/docs/en/build-with-claude/structured-outputs#prompt-modification-and-token-costs)).
* Check which models support each form: [mid-conversation system messages](https://platform.claude.com/docs/en/build-with-claude/mid-conversation-system-messages), and [per-message effort](https://platform.claude.com/docs/en/build-with-claude/effort-per-message), which is in beta.
* After a cache-invalidating change, confirm cache reads have not dropped; if they have, [cache diagnostics](https://platform.claude.com/docs/en/build-with-claude/cache-diagnostics) shows where the prefix diverged.

On an earlier model, Anthropic measured when to make such a change, on long sessions of the issue-triage agent described in [Trim input and context tokens](https://platform.claude.com/docs/en/about-claude/models/optimizing-for-cost-and-intelligence#trim-input-and-context-tokens)<sup>[18](https://platform.claude.com/docs/en/about-claude/models/optimizing-for-cost-and-intelligence#refs)</sup>. The sessions that made changes started at low effort, then switched to the default effort and added one tool. Making the two changes mid-session cost the most. Making them on the request that triggered the compaction cost nearly as much, because that request still carried the whole conversation and wrote it to the cache again. Making them on the next request, the first after the compaction, cost the least. Accuracy was within run-to-run noise. That model doesn’t run the prefix check. On a model that does, add the tool in a message instead: see [Add, remove, or turn off tools](https://platform.claude.com/docs/en/build-with-claude/preserved-thinking/change-tools-or-instructions#tool-changes), which is in beta. The following chart also shows sessions with no changes. They aren’t a like-for-like baseline, because they ran at the default effort throughout and two of them compacted a second time:

<Frame>
  ![Bar chart, cost per triage session: $0.81 USD no changes, $0.95 USD mid-session, $0.92 USD at compaction, $0.75 USD after](https://platform.claude.com/docs/images/cost-intel/compaction-timing.svg)
</Frame>

### Trim input and context tokens

Most agent requests carry tokens that never influence the answer. Trimming them rarely costs output quality, although not every lever here saved money when measured. Two places to look:

* **Input trimming.**

  * [Dynamic filtering](https://platform.claude.com/docs/en/agents-and-tools/tool-use/web-fetch-tool#dynamic-filtering) in the web fetch tool keeps boilerplate out of fetched pages.
  * [Image resizing](https://platform.claude.com/docs/en/build-with-claude/vision#evaluate-image-size) right-sizes vision inputs.
  * [Tool search with deferred loading](https://platform.claude.com/docs/en/agents-and-tools/tool-use/tool-search-tool) loads tool definitions only when needed (see [Defer unused tool definitions](https://platform.claude.com/docs/en/about-claude/models/optimizing-for-cost-and-intelligence#defer-unused-tool-definitions)).
  * [Programmatic tool calling](https://platform.claude.com/docs/en/agents-and-tools/tool-use/programmatic-tool-calling) lets Claude run several tool calls from code so only the filtered result enters the context; its documentation reports 24% fewer input tokens on agentic search benchmarks, with a higher score.
  * [Manage tool context](https://platform.claude.com/docs/en/agents-and-tools/tool-use/manage-tool-context) compares tool search, programmatic tool calling, prompt caching, and context editing.

* **Context lifecycle.** [Context editing](https://platform.claude.com/docs/en/build-with-claude/context-editing) clears stale tool results, and [automatic compaction](https://platform.claude.com/docs/en/build-with-claude/compaction-threshold) with its threshold stops long loops from carrying their whole history forward.

The levers interact with the cache and each other, so judge them by net effect, and use [cache diagnostics](https://platform.claude.com/docs/en/build-with-claude/cache-diagnostics) to confirm your cached prefix survives each change.

In measurements on an earlier model<sup>[28](https://platform.claude.com/docs/en/about-claude/models/optimizing-for-cost-and-intelligence#refs)</sup>, Anthropic ran them on an issue-triage agent working through 20 real bug reports with screenshots from a public repository, and on a longer variant of the same job with 2.6 times the tokens. With caching on, input trimming (image resizing and tool search) cut the cost of both runs further.

#### Defer unused tool definitions

Every tool definition attached to a request is input on every turn, and a few MCP servers add up to hundreds of them.

In a measurement on an earlier model<sup>[27](https://platform.claude.com/docs/en/about-claude/models/optimizing-for-cost-and-intelligence#refs)</sup>, Anthropic ran the triage agent with its own two tools plus a catalog of real tool definitions from public MCP servers, for a total of up to 502 tools, loading all of them or marking the extras `defer_loading` behind [tool search](https://platform.claude.com/docs/en/agents-and-tools/tool-use/tool-search-tool):

<Frame>
  ![Line chart: with all tools loaded, run cost rises from $0.55 USD to $1.02 USD at 502 tools; tool search keeps it at $0.56 USD](https://platform.claude.com/docs/images/cost-intel/tool-search.svg)
</Frame>

* With every definition loaded, the run cost rose as the catalog grew, tracking the schema tokens on each request.
* With tool search, the run cost stayed flat at every catalog size.
* Accuracy was in the same range either way, and the model never called a wrong tool, so at this scale unused definitions cost money, not correctness.
* [Keep your 3 to 5 most used tools loaded](https://platform.claude.com/docs/en/agents-and-tools/tool-use/tool-search-tool#deferred-tool-loading), so Claude can call them without searching first.
* On the same earlier model, deferring a public GitHub MCP server’s toolset (`default_config: {defer_loading: true}` on the [MCP connector](https://platform.claude.com/docs/en/agents-and-tools/mcp-connector)) cut the run cost at the same accuracy. With the toolset deferred and no tool search tool in the request, no run called the server’s tools.

#### Keep data files out of the prompt

When the model has to compute over a table, upload it with the [Files API](https://platform.claude.com/docs/en/build-with-claude/files) and let the model query it with [code execution](https://platform.claude.com/docs/en/agents-and-tools/tool-use/code-execution-tool) instead of pasting it in. Anthropic asked 25 aggregate questions<sup>[15](https://platform.claude.com/docs/en/about-claude/models/optimizing-for-cost-and-intelligence#refs)</sup> (sums, filtered counts, group-bys, and a date filter) over a 1,862-row public CSV, with the answers computed by pandas:

<Frame>
  ![Scatter chart: file uploaded with code execution, 25 of 25 correct at $0.40 USD; pasted into the prompt, 7 of 25 at $5.01 USD](https://platform.claude.com/docs/images/cost-intel/data-files.svg)
</Frame>

Pasted into the prompt, the table is about 91,000 input tokens on every request, and Claude Sonnet 5 answered 7 of 25 questions correctly. Uploaded, with code execution, it answered all 25, and the run cost about a twelfth as much. Claude Opus 5 showed the same pattern. Neither approach used prompt caching.

#### Manage the context lifecycle

The context levers only pay on a session long enough to need them:

<Frame>
  ![Bar chart by run length: context editing adds 73% on the short run; compaction saves 32% and pruning 39% on the long](https://platform.claude.com/docs/images/cost-intel/hygiene.svg)
</Frame>

Anthropic measured these levers on an earlier model without [preserved thinking](https://platform.claude.com/docs/en/build-with-claude/preserved-thinking)<sup>[28](https://platform.claude.com/docs/en/about-claude/models/optimizing-for-cost-and-intelligence#refs)</sup>:

* In these runs, the prune was a short function in the issue-triage agent’s own code: at each task boundary, it replaced each search result of over 2,000 characters with a one-line extract.
* On the 20-issue run the levers saved little or nothing, and context editing made the run cost more.
* On the long run the prune and compaction both cut the cost, while context editing changed nothing.
* If you use context editing, [clear in a few large batches](https://platform.claude.com/docs/en/build-with-claude/context-editing#context-editing-and-prompt-caching), because each clear costs a cache write.

<Note>
  Don’t use the prune on [models with preserved thinking](https://platform.claude.com/docs/en/build-with-claude/preserved-thinking/prefix-checks#outcomes), which include the newest models measured here. On these models, if your application edits an earlier turn, such as a tool result, the thinking blocks that already follow it become invalid. The request can then get a [400 error](https://platform.claude.com/docs/en/api/errors#thinking-block-conversation-mismatch).
</Note>

On models with preserved thinking:

* Use [server-side compaction](https://platform.claude.com/docs/en/build-with-claude/compaction) instead of the prune. Like server-side [context editing](https://platform.claude.com/docs/en/build-with-claude/context-editing), it doesn’t count as rewriting a tool result.
* [Send assistant turns back exactly](https://platform.claude.com/docs/en/build-with-claude/preserved-thinking/change-tools-or-instructions#append-assistant-turns-exactly-as-returned): dropping their thinking blocks can fail the request or [cost more output tokens](https://platform.claude.com/docs/en/build-with-claude/preserved-thinking/fix-bound-to-a-different-conversation#drop-block-cost).
* Turns that you keep after a compaction’s summary follow their own rules, and the request can still fail. [Compaction and preserved thinking](https://platform.claude.com/docs/en/build-with-claude/compaction-thinking-blocks) says when to send their thinking back and when to remove it.

### Batch work that can wait

Route every request no one is waiting on through the [Batch API](https://platform.claude.com/docs/en/build-with-claude/batch-processing), and keep the interactive path for the rest. The Batch API takes 50% off every token of a request, including cached ones, in exchange for results arriving any time within 24 hours.

* Batching is the second-largest free lever after caching for unattended agent work: evaluation runs, backfills, and scheduled jobs such as a recurring run of the issue-triage agent from the [token-trimming measurement](https://platform.claude.com/docs/en/about-claude/models/optimizing-for-cost-and-intelligence#trim-input-and-context-tokens).
* Batching combines with most of this page, but not with [fast mode](https://platform.claude.com/docs/en/build-with-claude/fast-mode), message threads, or Claude Managed Agents sessions (see [Claude Managed Agents pricing](https://platform.claude.com/docs/en/about-claude/pricing#claude-managed-agents-pricing)).

### Audit prompts against the current model

Audit prompts against the model you run now, and again whenever you change models: it is a free win.

* Each model generation responds to prompts differently, so a prompt accumulates text written for a model you no longer use.
* The usual case is over-specific instruction added to compensate for an older model: “verify twice,” “be maximally thorough,” a mandatory step-by-step procedure, or a hand-rolled reasoning scratchpad.
* A newer model follows such instructions to the letter, producing extra tool rounds and extra writing that you pay for with no gain in accuracy.

The audit is one command. The [Claude API skill](https://platform.claude.com/docs/en/agents-and-tools/agent-skills/claude-api-skill) that ships with Claude Code has a `prompt-audit` command that reads a project’s prompts and request code and reports what was written for a different model:

Let Claude Code audit your prompts for you

```text
/claude-api prompt-audit
```

This shortened excerpt shows the command run against a support-desk prompt and request code containing those patterns:

```text wrap
$ claude
> /claude-api prompt-audit

10 findings. The three that matter most:

1. budget_tokens returns a 400 on Opus 5 (support_agent.py:10). This code
   does not run against its own target model. Everything else here is
   quality; this one is an outage.
2. The prompt contains two live contradictions. Line 15 says confirm before
   every refund, line 17 says process every eligible refund immediately.
   Line 19 asks for a complete recap *and* a three-sentence maximum.
3. The reasoning scaffold and the 6-step script fight the model rather than
   steer it. <scratchpad> + "reason step by step" is now a request
   parameter, not prose; the mandatory 6-step procedure plus "investigate
   fully even when the ticket looks simple" forces four tool calls on a
   "where's my package" ticket.
...
-After any refund or escalation, verify twice before submitting: re-fetch
-the order, re-check every figure in your reply against the fresh lookup,
-and review the reply a second time for errors.
+Before submitting a refund or an escalation, re-fetch the order and confirm
+every figure in your reply matches the fresh lookup.
```

The command then proposes its edits as a diff (one hunk shown) and lists what it deliberately left alone: the refund window, the tone requirement, and the quality bar. You review a patch, not a rewrite.

Anthropic measured the effect on a support-desk evaluation<sup>[14](https://platform.claude.com/docs/en/about-claude/models/optimizing-for-cost-and-intelligence#refs)</sup>, across two migrations between earlier models:

<Frame>
  ![Scatter chart, support-desk evaluation: the old prompt costs more on the new model; audited, it is cheaper and as accurate](https://platform.claude.com/docs/images/cost-intel/prompt-audit.svg)
</Frame>

* From Claude Opus 4.8 to Claude Opus 5, prompts written for the older model cost more per ticket on the newer model, for no change in accuracy.
* Running the audit over the same prompts made Claude Opus 5 both cheaper than the unaudited version and more accurate, a gain outside the noise.
* From Claude Sonnet 4.6 to Claude Sonnet 5, the audit cut the cost per ticket at the same accuracy.

The two kinds of stale text have different costs:

<Frame>
  ![Bar charts per legacy pattern: over-obeyed instructions cost money; broken settings and contradictory rules cost accuracy](https://platform.claude.com/docs/images/cost-intel/prompt-audit-patterns.svg)
</Frame>

* Instructions the new model follows too literally cost money: removing “verify twice” cut Claude Opus 5’s cost per ticket, and removing “be maximally thorough” cut it almost as much.
* Text that no longer fits the model costs accuracy instead: a retired thinking setting, contradictory rules, and a hand-rolled scratchpad that conflicts with the model’s own thinking each restored accuracy on Claude Opus 5 when removed.

The same patterns tend to appear in tool descriptions and skills, which are worth auditing too.

## Trade cost against intelligence

These levers set where a single model sits between cost and intelligence. They are model choice, effort, re-running failures at a higher setting, budgets and caps, and an elapsed-time clock. If your model has a newer version, test the upgrade first ([Upgrade the model](https://platform.claude.com/docs/en/about-claude/models/optimizing-for-cost-and-intelligence#upgrade-the-model)). Otherwise, start with an effort sweep on your current model ([Tune effort](https://platform.claude.com/docs/en/about-claude/models/optimizing-for-cost-and-intelligence#tune-effort)). [Models overview](https://platform.claude.com/docs/en/models/overview) has the full lineup and prices.

### Compare models on cost per task

Compare models on cost per completed task, not per token, because you pay for failed attempts too. Some models, such as Claude Fable 5.2, have [data retention requirements](https://platform.claude.com/docs/en/manage-claude/api-and-data-retention#model-specific-data-retention-requirements), so check a model’s requirements before you try it. For most agent workloads, start with the [newest Claude Opus model](https://platform.claude.com/docs/en/models/overview#latest-models-comparison) at its default effort, and [measure it on your own workload](https://platform.claude.com/docs/en/about-claude/models/optimizing-for-cost-and-intelligence#measure-on-your-own-workload).

A more capable model can finish a task with less work, which can offset much of the per-token premium. Anthropic measured this on the SWE-bench Pro<sup>[3](https://platform.claude.com/docs/en/about-claude/models/optimizing-for-cost-and-intelligence#refs)</sup> subset, whose scores are not comparable to the public leaderboard, priced as a customer is billed:

<Frame>
  ![Scatter chart, SWE-bench Pro: Claude Opus 5.5 at low effort matches Sonnet 5.5's default for about 7% more per solved task](https://platform.claude.com/docs/images/cost-intel/cost-per-task-sonnet-5-5.svg)
</Frame>

The following table lists the results:

| Benchmark | Model | Effort | Score | Cost |
| ----- | ----- | ----- | ----- | ----- |
| SWE-bench Pro<sup>[3](https://platform.claude.com/docs/en/about-claude/models/optimizing-for-cost-and-intelligence#refs)</sup> subset | Claude Sonnet 5.5 | `high` (default) | 87.6% of tasks solved | $0.11 USD per solved task |
| SWE-bench Pro subset | Claude Opus 5.5 | `low` | 87.4% of tasks solved | $0.12 USD per solved task |
| SWE-bench Pro subset | Claude Opus 5.5 | `medium` (default) | 92.8% of tasks solved | $0.22 USD per solved task |
| SWE-bench Pro subset | Claude Fable 5.1 | `high` (default) | 92.3% of tasks solved (a single run) | $1.19 USD per solved task |
| Internal agentic-coding benchmark<sup>[11](https://platform.claude.com/docs/en/about-claude/models/optimizing-for-cost-and-intelligence#refs)</sup> | Claude Opus 5.5 | `medium` (default) | 86.6% | $0.84 USD per attempt |
| Internal agentic-coding benchmark | Claude Fable 5.2 | `medium` | 88.9% (a single run) | $1.34 USD per attempt |
| GPQA Diamond<sup>[9](https://platform.claude.com/docs/en/about-claude/models/optimizing-for-cost-and-intelligence#refs)</sup> | Claude Haiku 5.5 | `medium` (default) | 85% accuracy, compared with 91% for each of Claude Opus 5.5 and Claude Sonnet 5.5 | About a twentieth of Claude Opus 5.5’s cost per correct answer and about a tenth of Claude Sonnet 5.5’s |
| Claude Managed Agents task set<sup>[25](https://platform.claude.com/docs/en/about-claude/models/optimizing-for-cost-and-intelligence#refs)</sup>, 79 tasks | Claude Haiku 5.5 | `medium` | 93% of attempts passed (a single run) | About $0.011 USD per passed attempt |

On 463 of the 478 problems in the SWE-bench Pro subset, the ones whose reference solutions also pass with no network access (reference 3), Claude Fable 5.2 at `high`, its default on the Messages API, solved 96.3% of tasks for $1.39 USD per solved task. The same Claude Fable 5.1 run at its default, counted over these 463 problems, solved 92.4% for $1.17 USD. At `low`, Fable 5.2 solved 94.6% for $0.39 USD per solved task: more tasks than Fable 5.1 at its default, for about a third of the cost. At a similar pass rate, Claude Opus 5.5 still costs less per solved task on these problems: at its default it solved 93.1% for $0.22 USD, at `high` 95.5% for $0.30 USD, and at `xhigh` 96.5% for $0.75 USD, level with Fable 5.2 at `high` for a little over half the cost.

**What to do.**

* Use Claude Fable 5.2 for demanding reasoning and long-horizon agentic work, or when your evals on the newest Opus at higher effort still fall short. On the SWE-bench Pro subset, Claude Opus 5.5 cost about a fifth as much per solved task as Claude Fable 5.1, each at its default. Their scores matched, inside run-to-run noise, and both largely saturate that subset.
* At the other end, Claude Haiku 5.5 suits high-volume and latency-sensitive work with checkable outputs.
* Price every candidate in cost per completed task on your own traffic, including a stronger model at lower effort. Each of Claude Opus 5.5’s token prices, cache reads included, is twice Claude Sonnet 5.5’s. Yet on the SWE-bench Pro subset, Opus 5.5 at `low` cost about 7% more per solved task than Sonnet 5.5 at its default. It solved about the same share of tasks, inside run-to-run noise.
* Measure what a more expensive model buys on your own workload. On the 44 DeepResearch Bench II<sup>[7](https://platform.claude.com/docs/en/about-claude/models/optimizing-for-cost-and-intelligence#refs)</sup> tasks scored for every model, at default effort on the Messages API, Claude Opus 5.5 scored 2.4 points above Claude Sonnet 5.5 for 1.5 times the cost per task. Claude Fable 5.2 cost 4.3 times as much as Claude Sonnet 5.5 for no measurable gain in score, and 2.9 times as much as Claude Opus 5.5 for a score 1.9 points lower. Against Claude Fable 5.1, it cost 20% to 61% less at each effort level and scored 4.7 to 7.0 points lower. On all 50 tasks, Claude Opus 5.5 is not measurably ahead of Claude Sonnet 5.5: safeguards nearly always stopped it on four biology tasks that Claude Sonnet 5.5 answered, and a stopped attempt counts as a failure.
* Price the tail of your workload, not the median: compare models on the hardest tenth of your tasks, not the typical one.

The bill is decided by the tasks the cheaper model fails, because a failed task still bills its tokens, then the retry, then whatever the failure costs downstream. The tail is also where the money goes even when nothing fails. On a 20-problem WideSearch<sup>[1](https://platform.claude.com/docs/en/about-claude/models/optimizing-for-cost-and-intelligence#refs)</sup> run, two problems carried 43% of the spend:

<Frame>
  ![Bar chart of 20 WideSearch problems ranked by cost: the top two carry 43% of spend and the cheapest half 10%](https://platform.claude.com/docs/images/cost-intel/tail.svg)
</Frame>

The [multimodel strategies](https://platform.claude.com/docs/en/about-claude/models/optimizing-for-cost-and-intelligence#combine-models) exist to spend frontier intelligence on that tail without paying frontier rates for the rest.

### Upgrade the model

If your model has a newer version, test the newest one before you switch:

1. Check whether it has [data retention requirements](https://platform.claude.com/docs/en/manage-claude/api-and-data-retention#model-specific-data-retention-requirements).
2. Work through its guide in [Migration guides](https://platform.claude.com/docs/en/about-claude/models/migration-guide): changing only the model ID can cause errors.
3. [Audit your prompts](https://platform.claude.com/docs/en/about-claude/models/optimizing-for-cost-and-intelligence#audit-prompts-against-the-current-model) against it.
4. [Sweep effort](https://platform.claude.com/docs/en/about-claude/models/optimizing-for-cost-and-intelligence#tune-effort) on it: the default level, and how much the model thinks at each level, can differ.
5. Compare its score and [cost per completed task](https://platform.claude.com/docs/en/about-claude/models/optimizing-for-cost-and-intelligence#measure-on-your-own-workload) with your current model’s.

On the coding benchmarks in this section and in [Compare models](https://platform.claude.com/docs/en/about-claude/models/optimizing-for-cost-and-intelligence#compare-models-on-cost-per-task), no upgrade within a family solved fewer tasks. Most cost less per solved task. On SWE-bench Pro problems, two cost more per solved task and solved more: Claude Opus 5 against Claude Opus 4.8<sup>[3](https://platform.claude.com/docs/en/about-claude/models/optimizing-for-cost-and-intelligence#refs)</sup>, and Claude Fable 5.2 at `high` against Claude Fable 5.1. On a research benchmark, Claude Fable 5.2 cost less per task than Claude Fable 5.1 at each effort level and scored lower. Both Fable results are in Compare models.

On the SWE-bench Pro<sup>[3](https://platform.claude.com/docs/en/about-claude/models/optimizing-for-cost-and-intelligence#refs)</sup> subset and Terminal-Bench 3<sup>[20](https://platform.claude.com/docs/en/about-claude/models/optimizing-for-cost-and-intelligence#refs)</sup>, an agent works alone on one written task and tests check the result.

<Frame>
  ![Charts: on SWE-bench Pro, Opus 5.5 and Sonnet 5.5 cut cost per solved task most; on Terminal-Bench 3, Opus drops to $28 USD](https://platform.claude.com/docs/images/cost-intel/upgrade-ladder-sonnet-5-5.svg)
</Frame>

The following table lists selected upgrades:

| Benchmark | Upgrade | Effort | Score | Cost |
| ----- | ----- | ----- | ----- | ----- |
| SWE-bench Pro<sup>[3](https://platform.claude.com/docs/en/about-claude/models/optimizing-for-cost-and-intelligence#refs)</sup> subset | Claude Sonnet 4.6 to Claude Sonnet 5 | Default | 5 more points | 16% less per solved task |
| SWE-bench Pro subset | Claude Sonnet 5 to Claude Sonnet 5.5 | Default | About 10 more points | 87% less per solved task; 85% less at Claude Sonnet 5’s prices |
| SWE-bench Pro subset | Claude Opus 5 to Claude Opus 5.5 | Default: `high` to `medium` | About the same: 91.9% to 92.8% of tasks solved | 78% less per solved task; about 69% less at Claude Opus 5’s prices |
| SWE-bench Pro subset | Claude Fable 5 to Claude Fable 5.1 | Default | About the same score | 43% less per solved task |
| Terminal-Bench 3<sup>[20](https://platform.claude.com/docs/en/about-claude/models/optimizing-for-cost-and-intelligence#refs)</sup> | Claude Opus 4.7 to Claude Opus 4.8 | `high` | From 7% to 15% of tasks solved | From $183 USD to $63 USD per solved task |
| Terminal-Bench 3 | Claude Opus 4.8 to Claude Opus 5 | `high` | From 15% to 41% of tasks solved | From $63 USD to $28 USD per solved task, a 56% saving |
| Claude Managed Agents task set<sup>[25](https://platform.claude.com/docs/en/about-claude/models/optimizing-for-cost-and-intelligence#refs)</sup> | Claude Haiku 4.5 to Claude Haiku 5.5 | As served; `medium` on Claude Haiku 5.5 | From 62% to 93% of attempts passed, one run per model | From $0.041 USD to about $0.010 USD in token cost per attempt; about 84% less per passed attempt |

**When it pays.**

* The size of the saving depends on the work. From Claude Opus 5 to Claude Opus 5.5, it is 78% per solved task on the SWE-bench Pro subset and 40% on typical workloads ([Introducing Claude Opus 5.5](https://www.anthropic.com/news/claude-opus-5-5)). From Claude Sonnet 5 to Claude Sonnet 5.5, it is 87% on the same subset and up to 30% for most work ([Introducing Claude Sonnet 5.5](https://www.anthropic.com/news/claude-sonnet-5-5)).
* Where older models already solve most tasks, the cost of each attempt decides the saving: on the SWE-bench Pro subset, Claude Opus 5.5 scores about the same as Claude Opus 5 for 78% less per solved task.
* Where older models mostly fail, the pass rate decides the saving: on Terminal-Bench 3<sup>[20](https://platform.claude.com/docs/en/about-claude/models/optimizing-for-cost-and-intelligence#refs)</sup>, the upgrade from Claude Opus 4.8 to Claude Opus 5 raises tasks solved from 15% to 41% and costs 56% less per solved task.
* Compare on cost per solved task, not per token: the same text costs about 30% more tokens on Claude 4.7 and later models, so a per-token comparison makes the newer models look more expensive by construction.

### Tune effort

Sweep effort on your own workload before you add a second model. Lower effort usually costs less per task and is often faster. How much accuracy it gives up depends on the task and the model.

The [effort parameter](https://platform.claude.com/docs/en/build-with-claude/effort) governs how much thinking, tool calling, and self-verification the model does. Its default on the Messages API differs by model (see [Effort levels](https://platform.claude.com/docs/en/build-with-claude/effort#effort-levels)).

The following table lists Anthropic’s measurements on two benchmarks; scores and costs are not comparable between the two benchmarks. Costs are per task, not per solved task as in [Compare models on cost per task](https://platform.claude.com/docs/en/about-claude/models/optimizing-for-cost-and-intelligence#compare-models-on-cost-per-task). Each score pools two runs on SWE-bench Pro and three on DeepResearch Bench II, unless its cell says otherwise:

| Benchmark | Model | Effort | Score | Cost per task |
| ----- | ----- | ----- | ----- | ----- |
| SWE-bench Pro<sup>[3](https://platform.claude.com/docs/en/about-claude/models/optimizing-for-cost-and-intelligence#refs)</sup> subset | Claude Opus 5.5 | `low` | 87.4% of tasks solved | $0.11 USD |
| SWE-bench Pro subset | Claude Opus 5.5 | `medium` (default) | 92.8% of tasks solved | $0.21 USD |
| SWE-bench Pro subset | Claude Opus 5.5 | `high` | 95.3% of tasks solved | $0.29 USD |
| SWE-bench Pro subset | Claude Opus 5.5 | `xhigh` | 96.7% of tasks solved (a single run) | $0.74 USD |
| DeepResearch Bench II<sup>[7](https://platform.claude.com/docs/en/about-claude/models/optimizing-for-cost-and-intelligence#refs)</sup> | Claude Fable 5.2 | `low` | Rubric score 54.5% | $1.49 USD |
| DeepResearch Bench II | Claude Fable 5.2 | `medium` | Rubric score 55.0% | $2.16 USD |
| DeepResearch Bench II | Claude Fable 5.2 | `high` (default on the Messages API) | Rubric score 57.7% | $4.82 USD |

The following chart plots accuracy against cost per task for Claude Opus 5.5 on the SWE-bench Pro<sup>[3](https://platform.claude.com/docs/en/about-claude/models/optimizing-for-cost-and-intelligence#refs)</sup> subset:

<Frame>
  ![Line chart of accuracy against cost per task by effort: steep from low to high for Claude Opus 5.5 on SWE-bench Pro](https://platform.claude.com/docs/images/cost-intel/effort-sweep-opus-5-5-swe-bench-pro.svg)
</Frame>

The following chart plots rubric score against cost per task for Claude Fable 5.1 on DeepResearch Bench II<sup>[7](https://platform.claude.com/docs/en/about-claude/models/optimizing-for-cost-and-intelligence#refs)</sup>:

<Frame>
  ![Line chart, DeepResearch Bench II, Fable 5.1: rubric score 60.5% at low effort, 60.5% at medium, 63.0% at high, as cost rises](https://platform.claude.com/docs/images/cost-intel/effort-limit-repriced.svg)
</Frame>

**What to do.**

* Sweep two or three effort levels on a sample of your own traffic, each in a separate session. Changing top-level effort mid-session [invalidates the cache](https://platform.claude.com/docs/en/about-claude/models/optimizing-for-cost-and-intelligence#what-breaks-the-cache) and distorts the comparison. The curve is the baseline any multimodel strategy must beat ([step 2 of measuring on your own workload](https://platform.claude.com/docs/en/about-claude/models/optimizing-for-cost-and-intelligence#measure-on-your-own-workload)).
* On long-horizon coding, effort is a real tradeoff, which [re-running failures at higher effort](https://platform.claude.com/docs/en/about-claude/models/optimizing-for-cost-and-intelligence#re-run-failures-at-higher-effort) turns back into a saving. At `medium`, Claude Sonnet 5.5 scored about 7 points lower than at its default, `high`, on the SWE-bench Pro<sup>[3](https://platform.claude.com/docs/en/about-claude/models/optimizing-for-cost-and-intelligence#refs)</sup> subset for about 59% of the cost per task (2 runs each), and scored 62.7% compared with 77.8% on the internal agentic-coding benchmark<sup>[11](https://platform.claude.com/docs/en/about-claude/models/optimizing-for-cost-and-intelligence#refs)</sup> (1 attempt per task).
* At `xhigh` and `max`, Claude Sonnet 5.5 can start its own rounds of review after it finishes a task, which takes more time and tokens. To keep that work on the task, add the prompt under “Thoroughness at `xhigh` and `max` effort” in [Prompting Claude Sonnet 5.5](https://platform.claude.com/docs/en/build-with-claude/prompt-engineering/prompting-claude-sonnet-5-5#steer-initiative-and-scope) to your system prompt.
* On research tasks, measure the model you ship. Claude Fable 5.2 scored 3.3 points higher at `high` than at `low` on DeepResearch Bench II, for 3.2 times the cost, and not measurably higher at `medium` than at `low`; Claude Opus 5.5 scored 13.3 points lower at `low` than at `medium` on DRACO<sup>[21](https://platform.claude.com/docs/en/about-claude/models/optimizing-for-cost-and-intelligence#refs)</sup>. The two results come from different models on different benchmarks, so they show that the answer varies, not why.
* At `low`, Claude Opus 5.5’s typical task took 84% less time than at `medium` on DRACO<sup>[21](https://platform.claude.com/docs/en/about-claude/models/optimizing-for-cost-and-intelligence#refs)</sup>, 30% less on HLE<sup>[22](https://platform.claude.com/docs/en/about-claude/models/optimizing-for-cost-and-intelligence#refs)</sup>, and 47% less on an internal set of physics problems<sup>[23](https://platform.claude.com/docs/en/about-claude/models/optimizing-for-cost-and-intelligence#refs)</sup>, and it scored 13.3, 3.4, and 14.0 points lower (3, 3, and 4 attempts per task).
* On an internal defect-search benchmark<sup>[8](https://platform.claude.com/docs/en/about-claude/models/optimizing-for-cost-and-intelligence#refs)</sup> (10 runs per setting), Claude Opus 5.5 scored 34 points lower at `low` than at `medium`, for about a fifth of the cost. Claude Fable 5.2 scored 4.3 points lower at `low` than at `high`, for 37% less.

### Re-run failures at higher effort

When a task’s outcome is checkable, the cheapest policy on the effort curve is not a fixed setting: run every task at a low setting and re-run only the failures at a higher one.

Anthropic computed this policy task by task from the Claude Opus 5.5 effort runs on the SWE-bench Pro<sup>[3](https://platform.claude.com/docs/en/about-claude/models/optimizing-for-cost-and-intelligence#refs)</sup> subset in [Tune effort](https://platform.claude.com/docs/en/about-claude/models/optimizing-for-cost-and-intelligence#tune-effort):

<Frame>
  ![Chart, SWE-bench Pro, Opus 5.5: low or medium effort with failures re-run at high matches any fixed effort for less than high](https://platform.claude.com/docs/images/cost-intel/escalation-opus-5-5.svg)
</Frame>

In the following table, the re-run costs count the failed cheap attempts:

| Policy | Tasks solved | Cost per task |
| ----- | ----- | ----- |
| `low`, failures re-run at `high` | About 97% | About $0.17 USD |
| `medium`, failures re-run at `high` | About 97% | About $0.24 USD |
| Everything at `high` | 95.3% | $0.29 USD |

* At `low`, 13% of tasks failed. With those re-run at `high`, the pass rate was slightly higher than with everything at `high`, for a little over half the cost.
* Use this policy for the saving, not the lift. Most of the small lift is the second attempt: re-running the failures of one `high` run at `high` scores about the same, for more money.

Two conditions apply. First, you need a failure signal (here, the benchmark’s own tests); a checker that passes bad work lets those failures through. Second, every first-pass failure takes two runs’ worth of wall-clock time, so the saving is paid for in latency on the failures.

### Set budgets and output caps

Two controls do two different jobs: a session budget caps what one Claude Managed Agents session can spend, and `max_tokens` caps the length of one response. Set each where it applies, with a [workspace spend limit](https://platform.claude.com/docs/en/api/rate-limits#setting-lower-limits-for-workspaces) as the final backstop.

* **Session budgets on Claude Managed Agents** are a hard stop on spend. A [session budget](https://platform.claude.com/docs/en/managed-agents/budgets) is a dollar cap on one session’s [list cost](https://platform.claude.com/docs/en/managed-agents/budgets#how-list-cost-is-measured), which the platform meters for tokens, web searches, and session running time.
* At the cap, or a fraction past it, the session pauses with `stop_reason: budget_reached`; raising the budget resumes it. It is platform-enforced and works on any model with a list price. Deployments apply the same budget to each session they start.
* **`max_tokens`** caps a single response, invisibly to the model, so lowering it does not make the model economize. The turns that needed the room are discarded and still billed. Retrying capped attempts rarely helps: at the same cap most of them fail again, and at a higher one you also pay for the wasted attempt.
* Set `max_tokens` to 64,000 for agentic work, or to 128,000, the maximum, when a single cut-off attempt is costly. [Stream responses](https://platform.claude.com/docs/en/build-with-claude/streaming) that large, treat [`stop_reason: max_tokens`](https://platform.claude.com/docs/en/build-with-claude/handling-stop-reasons#max-tokens) as a failure, and save money with effort, which the model can see.
* Leave room for thinking in `max_tokens`, even for a one-word answer. Thinking counts toward the cap, and [many models think by default](https://platform.claude.com/docs/en/build-with-claude/thinking/reference/configuration#thinking-types-by-model), so a response can end before any text (see [Thinking troubleshooting](https://platform.claude.com/docs/en/build-with-claude/thinking-troubleshooting#stopped-at-max-tokens)). You pay for the tokens generated, not for the cap, and lower effort usually generates fewer.

The following table shows what each model solved and what a solved task cost at each cap on an internal repository-task benchmark<sup>[12](https://platform.claude.com/docs/en/about-claude/models/optimizing-for-cost-and-intelligence#refs)</sup>, one attempt per task, each model at its default effort on the Messages API. The rows at 16,384 average two runs, and the other rows are one run each:

| Model | `max_tokens` | Attempts ended by the cap | Tasks solved | Cost per solved task |
| ----- | ----- | ----- | ----- | ----- |
| Claude Opus 5.5 | 16,384 | 25% | 57.6% | $5.38 USD at list prices |
| Claude Opus 5.5 | 64,000 | 0% | 75.6% | $5.38 USD at list prices |
| Claude Opus 5.5 | 128,000 | 0% | 68.9% | $5.94 USD at list prices |
| Claude Fable 5.2 | 16,384 | 85% | 20.3% | $27.96 USD at list prices |
| Claude Fable 5.2 | 64,000 | 2% | 77.4% | $24.42 USD at list prices |
| Claude Fable 5.2 | 128,000 | 0% | 78.2% | $24.52 USD at list prices |

**Claude Opus 5.5 at 64,000 and 128,000:** No attempt was cut off at either cap, so the cap does not explain why these two rows differ in tasks solved or in cost per solved task. Each row is one run.

Compare the caps within each model. The two models were measured in separate runs.

On the internal repository tasks<sup>[12](https://platform.claude.com/docs/en/about-claude/models/optimizing-for-cost-and-intelligence#refs)</sup>, almost every turn finishes far below a 16,384-token cap, but one longer turn ends the whole attempt: with a higher cap, 1.7% of Claude Fable 5.2’s turns passed 16,384 tokens, and at 16,384 the cap ended 85% of its attempts. The rare long turn is what a higher cap buys (Claude Opus 5.5 and Claude Fable 5.1 are the two models in this chart):

<Frame>
  ![Dot plot of per-turn output for Opus 5.5 and Fable 5.1: medians a few hundred tokens, longest 61k and 128k, against the caps](https://platform.claude.com/docs/images/cost-intel/max-tokens-ladder-opus-5-5.svg)
</Frame>

Ask for shorter answers. Output tokens cost five times input tokens on Claude Haiku 5.5, Claude Sonnet 5.5, Claude Opus 5.5, Claude Fable 5.2, and Claude Fable 5.1, and in an agent loop every token the model writes comes back as input on every later turn, so you pay for a long answer again and again.

In a measurement on an earlier model<sup>[26](https://platform.claude.com/docs/en/about-claude/models/optimizing-for-cost-and-intelligence#refs)</sup>, Anthropic ran a small agent that triages bug reports ([Trim input and context tokens](https://platform.claude.com/docs/en/about-claude/models/optimizing-for-cost-and-intelligence#trim-input-and-context-tokens)) under three final-answer instructions, three runs each, with the same model and tools:

* The original asked for two lines.
* The shorter variant asked for one.
* The longer variant asked for a memo with six headed sections.

The following chart plots the cost per run of each format:

<Frame>
  ![Bar chart: one-line format $0.49 USD per run, original two-line format $0.57 USD, memo $1.40 USD, all 78% to 85% correct](https://platform.claude.com/docs/images/cost-intel/output-format.svg)
</Frame>

All three scored within run-to-run noise of each other against the correct labels, so the formats differ in what you pay far more than in what they get right. Ask for the answer you will read, not the one that looks thorough.

### Show the model elapsed time

To make an agent finish sooner and cost less, tell it that time matters, and show it the elapsed time on every request. In Anthropic’s measurement, the two changes cut the time of a single Claude Opus 5.5 agent at `medium` effort by 47% and its cost by 60% on the typical (median) DRACO<sup>[21](https://platform.claude.com/docs/en/about-claude/models/optimizing-for-cost-and-intelligence#refs)</sup> research task, and its average score was 4.1 points lower.

On HLE<sup>[22](https://platform.claude.com/docs/en/about-claude/models/optimizing-for-cost-and-intelligence#refs)</sup> and an internal physics set<sup>[23](https://platform.claude.com/docs/en/about-claude/models/optimizing-for-cost-and-intelligence#refs)</sup>, the typical task took 14% and 7% less time, and the physics score was 3.0 points lower. Lowering effort to `low` saved more time and cost than the changes did, and lost more score (reference 21). Check the score on your own tasks before you adopt the changes.

Reference 21 gives the exact text used for both changes in the measured runs. For working code, see the Claude Cookbook recipe [Multi-agent teams under latency pressure and budgets](https://github.com/anthropics/claude-cookbooks/blob/main/patterns/agents/latency_multi_agent.ipynb), which applies both changes to a team of agents. To use the system prompt instead of the first `user` message to say that time matters, see [Time signals for multiagent harnesses](https://platform.claude.com/docs/en/build-with-claude/prompt-engineering/prompting-claude-opus-5-5#time-signals-for-multi-agent-harnesses).

The following chart also plots a team, whose lead agent rarely started helpers, and a single agent at `low` effort:

<Frame caption="With both changes, a single agent took 47% less time on the typical DRACO task, and its average score was 4.1 points lower.">
  ![Scatter and bar charts, DRACO, HLE, and the physics set: the changes save the most time on DRACO, for a few points of score](https://platform.claude.com/docs/images/cost-intel/time-awareness.svg)
</Frame>

To pay for speed instead, set `speed: "fast"` on Claude Fable 5.2 or Claude Opus 5.5. [Fast mode](https://platform.claude.com/docs/en/build-with-claude/fast-mode) gives up to 2.5x higher output tokens per second at twice the standard token prices. Switching speed mid-conversation misses the prompt cache.

## Combine models

Tune one model before you add a second: sweep effort on your current model first, because most workloads end there, and if the sweep shows a gap, price the stronger model alone at low effort. Build a pairing only if it beats the single model’s whole curve of score against spend. On your own workload, judge a pairing against the same model at lower effort and against the next model down running alone.

The following table compares the two strategies:

| Strategy | Control flow | Frontier model’s role | Fits | Frontier cost scales with |
| ----- | ----- | ----- | ----- | ----- |
| **Advisor** | Smaller model runs the loop, escalates on demand | Consulted for plans and corrections | Serial work that is hard in spots, such as a coding agent’s many turns between a few real decisions | How often the executor gets stuck |
| **Orchestrator** | Frontier model runs the loop, delegates the bulk work | Plans, dispatches, and synthesizes | Work that fans out across genuinely independent files, documents, or cases, especially more than one context window of it | How hard the pieces are to coordinate |

### Advisor strategy: escalate hard decisions

An advisor can help only when the executor consults it.

In Anthropic’s measurements, the one pairing whose executor consulted often, on a coding benchmark, scored 1.7 points higher than the executor alone at the same effort, at the edge of run-to-run noise, for about 2.1 times the cost. Where the executor rarely or never consulted, the pairing scored within run-to-run noise of the executor alone, or lower.

To turn it on, add the [advisor tool](https://platform.claude.com/docs/en/agents-and-tools/tool-use/advisor-tool), a beta feature, to your request. On Claude Managed Agents, [give the session an advisor](https://platform.claude.com/docs/en/managed-agents/multiagent-orchestration#give-the-session-an-advisor). For Claude Code, see [escalating hard decisions with the advisor tool](https://code.claude.com/docs/en/advisor).

<Frame>
  ![Diagram of the advisor strategy: an executor model runs the main loop and calls a Claude Fable 5.1 advisor on demand](https://platform.claude.com/docs/images/model-routing-advisor-strategy.svg)
</Frame>

The following table compares each pairing with its executor alone at the same effort:

| Benchmark | Score | Cost | Advisor consulted |
| ----- | ----- | ----- | ----- |
| Internal agentic-coding benchmark<sup>[11](https://platform.claude.com/docs/en/about-claude/models/optimizing-for-cost-and-intelligence#refs)</sup> | 90.1%, 1.7 points over the executor alone, at the edge of run-to-run noise | $2.92 USD per attempt, about 2.1 times the executor alone | About 1.4 times per attempt; 4% of attempts received no advice |
| GPQA Diamond<sup>[9](https://platform.claude.com/docs/en/about-claude/models/optimizing-for-cost-and-intelligence#refs)</sup> | Within run-to-run noise of the executor alone | 12% more per question for Claude Haiku 5.5, 25% more for Claude Sonnet 5.5 | On none of the 198 questions, in two runs each; no system prompt asked for consultations |
| Chartography<sup>[13](https://platform.claude.com/docs/en/about-claude/models/optimizing-for-cost-and-intelligence#refs)</sup> | 61.7, 7 points below the executor alone and beyond run-to-run noise | About the same as the executor alone | On 1 of 300 tasks |

* **Internal agentic-coding benchmark.** Claude Opus 5.5 at `high`, with a Claude Fable 5.1 advisor.
* **GPQA Diamond.** Claude Haiku 5.5 or Claude Sonnet 5.5 at each model’s default (`medium` and `high`), with a Claude Opus 5.5 advisor.
* **Chartography.** Claude Opus 5.5 at `low`, with a Claude Fable 5.1 advisor.

The advisor can only hand over capability the executor lacks: on GPQA Diamond, Claude Sonnet 5.5 alone tied Claude Opus 5.5 alone at 91% with refusals counted as wrong, but only because Opus 5.5 refused six biology questions per run compared with Sonnet 5.5’s one. On the questions each answered, Opus 5.5 led by about 2 points.

On the coding benchmark, the pairing’s gain is at the edge of run-to-run noise, and it lands about on Claude Opus 5.5’s own effort curve, so the advisor bought about what more effort does. The following chart plots the pairing against that curve and Claude Fable 5.1’s from August:

<Frame>
  ![Coding benchmark: Opus 5.5 at high with a Fable 5.1 advisor gains 1.7 points for 2.1 times the cost, near its effort curve](https://platform.claude.com/docs/images/cost-intel/internal-coding-advisor-opus-5-5.svg)
</Frame>

**What to do.**

* Measure the consult rate on your own tasks. The advisor tool’s definition, about 1,000 prompt tokens per request, adds cost even when the executor never consults. With [prompt caching](https://platform.claude.com/docs/en/about-claude/models/optimizing-for-cost-and-intelligence#cache-repeated-context), a multi-turn agent loop pays for the definition at the cache-read price after the first request, so this overhead matters most for short, single-request tasks.
* If the executor rarely consults, see [Prompting for coding and agent tasks](https://platform.claude.com/docs/en/agents-and-tools/tool-use/advisor-tool#prompting-for-coding-and-agent-tasks) for system prompts that ask for consultations, and measure again after you add one. On 20 SWE-bench Pro<sup>[3](https://platform.claude.com/docs/en/about-claude/models/optimizing-for-cost-and-intelligence#refs)</sup> problems, the suggested prompt made no clear difference for Claude Sonnet 5.5.
* Restore the executor’s effort if the consult rate collapses. In measurements on earlier models, one pairing that consulted on most tasks at the default effort consulted on few when effort was lowered, and then scored below the executor alone at its default effort (SWE-bench Pro<sup>[3](https://platform.claude.com/docs/en/about-claude/models/optimizing-for-cost-and-intelligence#refs)</sup>).
* Recheck at every model release, because releases move both the capability gap and the price ratio.

### Orchestrator strategy: delegate bulk work

In Anthropic’s measurements, delegation came out ahead in only two situations:

* Routine work with a long cost tail (an easy slice of BrowseComp<sup>[4](https://platform.claude.com/docs/en/about-claude/models/optimizing-for-cost-and-intelligence#refs)</sup>, on earlier models)
* Work larger than one context window (an internal defect-search benchmark<sup>[8](https://platform.claude.com/docs/en/about-claude/models/optimizing-for-cost-and-intelligence#refs)</sup>)

When the work is one dependent chain, or fits in a single context without a long cost tail, the orchestrator’s model alone at lower effort came out ahead in every case measured on earlier models (the harder BrowseComp set and DeepWideSearch<sup>[6](https://platform.claude.com/docs/en/about-claude/models/optimizing-for-cost-and-intelligence#refs)</sup>); independent external work reports the same pattern<sup>[5](https://platform.claude.com/docs/en/about-claude/models/optimizing-for-cost-and-intelligence#refs)</sup>.

To build an orchestrator, use [multiagent orchestration](https://platform.claude.com/docs/en/managed-agents/multiagent-orchestration) in Claude Managed Agents: configure an orchestrator agent and the subagents it can call, each with its own model.

<Frame>
  ![Diagram of the orchestrator strategy: a frontier model fans subtasks out to three lower-cost worker models](https://platform.claude.com/docs/images/model-routing-orchestrator-strategy.svg)
</Frame>

The following chart plots 9 of the defect-search benchmark’s 17 configurations by cost and score (none of Claude Fable 5.2’s five):

<Frame>
  ![Scatter chart, defect search: Opus 5.5 with Sonnet 5.5 subagents matches Opus 5.5 alone, at medium, for about a third less](https://platform.claude.com/docs/images/cost-intel/corpus-pareto.svg)
</Frame>

**What to do.**

* **Routine work with a long cost tail:** measure this case first, for accuracy as well as cost. The measurement behind it covers only problems that the delegated configuration answered correctly in every run (reference 4).
* **Work larger than one context window:** split it into parts, one session or one subagent per part. On the defect-search benchmark<sup>[8](https://platform.claude.com/docs/en/about-claude/models/optimizing-for-cost-and-intelligence#refs)</sup>, Claude Opus 5.5 with Claude Sonnet 5.5 subagents cost about a third less than one Claude Opus 5.5 session per part at its default effort, and scored about the same. Claude Fable 5.2 as the orchestrator in Claude Opus 5.5’s place cost 19% more and scored about the same. Alone, from `low` to `high`, Claude Fable 5.2 scored 1.6 to 5.9 points higher than Claude Opus 5.5 alone at `high`, for 1.5 to 2.4 times the cost, and 3.2 to 7.5 points higher than with Claude Sonnet 5.5 subagents, for 2.2 to 3.4 times the cost. It also scored higher than Claude Fable 5.1 alone at each effort level: 3.6 points at `low`, for 32% less; 3.8 at `medium`, for 37% less; and 6.1 at `high`, for 21% less.
* **Claude Haiku 5.5 subagents on coding tasks:** compare them with lower effort first. On an internal coding benchmark on Claude Managed Agents, they were an alternative to lowering effort, not better. Adding them to Claude Opus 5.5 at `medium`, with a short delegation prompt, cut cost per attempt by 32% and the pass rate by about 4 percentage points (95% interval 1.3 to 7.1), about what a mix of `low` and `medium` without subagents would give at that cost<sup>[29](https://platform.claude.com/docs/en/about-claude/models/optimizing-for-cost-and-intelligence#refs)</sup>.

## Measure on your own workload

Measure on your own workload: the numbers on this page reflect list prices at the time of measurement and will drift as models and prices change, and your escalation rate, how cleanly tasks split, and transcript length move them too. The method stays the same:

1. Pull a few tasks from production logs, weighted like real traffic, and [write outcome checks](https://platform.claude.com/docs/en/test-and-evaluate/develop-tests) for each: tests pass, ticket closed, row count correct. Record cost per task beside the score.
2. Baseline the model tiers across effort levels, not only the default, and plot score against spend. A multimodel configuration must beat the single model’s whole curve.
3. If the curve shows a gap effort can’t close, add the multimodel strategy that fits and re-run the suite.
4. Run the winner in shadow on a traffic slice before cutover, then keep the suite running.

**How to price a task.** Price each of the five token counts in a response’s `usage` at its own rate: uncached input, 5-minute and 1-hour cache writes at 1.25x and 2x the input price, cache reads, and output. Sum them across the task’s requests (the [Usage and Cost Analytics API](https://platform.claude.com/docs/en/manage-claude/usage-cost-analytics-api) reports the aggregate). On Claude Haiku 5.5, use the rates for each request’s prompt length, counting cache reads and writes (see [Long context pricing](https://platform.claude.com/docs/en/about-claude/pricing#long-context-pricing)). When `usage.speed` is `"fast"`, use the [fast mode rates](https://platform.claude.com/docs/en/about-claude/pricing#fast-mode-pricing).

The following example computes one request’s cost at Claude Opus 5.5’s list prices. Change the three prices for another model:

<CodeGroup exclude="shell:cURL, shell:CLI">
  <CodeGroupItem language="cURL">
    This calculation needs more logic than a single shell command. Use the [Anthropic SDK](https://platform.claude.com/docs/en/cli-sdks-libraries/overview) to run it.
  </CodeGroupItem>

  <CodeGroupItem language="CLI">
    This calculation needs more logic than a single shell command. Use the [Anthropic SDK](https://platform.claude.com/docs/en/cli-sdks-libraries/overview) to run it.
  </CodeGroupItem>

  ```python Python
  INPUT_PER_MTOK = 4.00  # Claude Opus 5.5
  # 0.05x the input price on Claude Opus 5.5; the multiplier differs by model
  CACHE_READ_PER_MTOK = 0.20
  OUTPUT_PER_MTOK = 20.00

  client = anthropic.Anthropic()
  response = client.messages.create(
      model="claude-opus-5-5",
      max_tokens=1024,
      messages=[{"role": "user", "content": "Hello, Claude"}],
  )
  usage = response.usage
  cache_writes = usage.cache_creation
  writes_1h = cache_writes.ephemeral_1h_input_tokens if cache_writes else 0
  writes_5m = cache_writes.ephemeral_5m_input_tokens if cache_writes else 0
  cost = (
      usage.input_tokens * INPUT_PER_MTOK
      # 1-hour cache writes bill at 2x the input price, 5-minute at 1.25x; reads at the cache-read price.
      + writes_1h * INPUT_PER_MTOK * 2.0
      + writes_5m * INPUT_PER_MTOK * 1.25
      + (usage.cache_read_input_tokens or 0) * CACHE_READ_PER_MTOK
      + usage.output_tokens * OUTPUT_PER_MTOK
  ) / 1_000_000
  print(f"Request cost: ${cost:.6f}")
  ```

  ```typescript TypeScript
  const INPUT_PER_MTOK = 4.0; // Claude Opus 5.5
  const CACHE_READ_PER_MTOK = 0.2; // 0.05x the input price on Claude Opus 5.5; the multiplier differs by model
  const OUTPUT_PER_MTOK = 20.0;

  const client = new Anthropic();
  const response = await client.messages.create({
    model: "claude-opus-5-5",
    max_tokens: 1024,
    messages: [{ role: "user", content: "Hello, Claude" }]
  });
  const usage = response.usage;
  const cost =
    (usage.input_tokens * INPUT_PER_MTOK +
      (usage.cache_creation?.ephemeral_1h_input_tokens ?? 0) * INPUT_PER_MTOK * 2 + // 1-hour cache write
      (usage.cache_creation?.ephemeral_5m_input_tokens ?? 0) * INPUT_PER_MTOK * 1.25 + // 5-minute cache write
      (usage.cache_read_input_tokens ?? 0) * CACHE_READ_PER_MTOK + // cache read
      usage.output_tokens * OUTPUT_PER_MTOK) /
    1_000_000;
  console.log(`Request cost: $${cost.toFixed(6)}`);
  ```

  ```csharp C#
  const double InputPerMtok = 4.00; // Claude Opus 5.5
  const double CacheReadPerMtok = 0.20; // 0.05x the input price on Claude Opus 5.5; the multiplier differs by model
  const double OutputPerMtok = 20.00;

  AnthropicClient client = new();
  var response = await client.Messages.Create(
      new MessageCreateParams
      {
          Model = Model.ClaudeOpus5_5,
          MaxTokens = 1024,
          Messages = [new UserMessageParam { Content = "Hello, Claude" }],
      }
  );
  var usage = response.Usage;
  double cost =
      (
          usage.InputTokens * InputPerMtok
          + (usage.CacheCreation?.Ephemeral1hInputTokens ?? 0) * InputPerMtok * 2.00 // 1-hour cache write
          + (usage.CacheCreation?.Ephemeral5mInputTokens ?? 0) * InputPerMtok * 1.25 // 5-minute cache write
          + (usage.CacheReadInputTokens ?? 0) * CacheReadPerMtok // cache read
          + usage.OutputTokens * OutputPerMtok
      ) / 1_000_000;
  Console.WriteLine($"Request cost: ${cost:F6}");
  ```

  ```go Go
  const (
  	inputPerMTok     = 4.00 // Claude Opus 5.5
  	cacheReadPerMTok = 0.20 // 0.05x the input price on Claude Opus 5.5; the multiplier differs by model
  	outputPerMTok    = 20.00
  )

  // ...
  	client := anthropic.NewClient()

  	response, err := client.Messages.New(context.TODO(), anthropic.MessageNewParams{
  		Model:     anthropic.ModelClaudeOpus5_5,
  		MaxTokens: 1024,
  		Messages: []anthropic.MessageParam{
  			anthropic.NewUserMessage(anthropic.NewTextBlock("Hello, Claude")),
  		},
  	})
  	if err != nil {
  		log.Fatal(err)
  	}

  	usage := response.Usage
  	cost := (float64(usage.InputTokens)*inputPerMTok +
  		float64(usage.CacheCreation.Ephemeral1hInputTokens)*inputPerMTok*2.00 + // 1-hour cache write
  		float64(usage.CacheCreation.Ephemeral5mInputTokens)*inputPerMTok*1.25 + // 5-minute cache write
  		float64(usage.CacheReadInputTokens)*cacheReadPerMTok + // cache read
  		float64(usage.OutputTokens)*outputPerMTok) / 1_000_000
  	fmt.Printf("Request cost: $%.6f\n", cost)
  ```

  ```java Java
  static final double INPUT_PER_MTOK = 4.00; // Claude Opus 5.5
  static final double CACHE_READ_PER_MTOK = 0.20; // 0.05x the input price on Claude Opus 5.5; the multiplier differs by model
  static final double OUTPUT_PER_MTOK = 20.00;

  void main() {
      AnthropicClient client = AnthropicOkHttpClient.fromEnv();

      Message response = client.messages().create(MessageCreateParams.builder()
          .model(Model.CLAUDE_OPUS_5_5)
          .maxTokens(1024)
          .addUserMessage("Hello, Claude")
          .build());

      Usage usage = response.usage();
      long writes1h = usage.cacheCreation().map(CacheCreation::ephemeral1hInputTokens).orElse(0L);
      long writes5m = usage.cacheCreation().map(CacheCreation::ephemeral5mInputTokens).orElse(0L);
      double cost = (usage.inputTokens() * INPUT_PER_MTOK
          + writes1h * INPUT_PER_MTOK * 2.00 // 1-hour cache write
          + writes5m * INPUT_PER_MTOK * 1.25 // 5-minute cache write
          + usage.cacheReadInputTokens().orElse(0L) * CACHE_READ_PER_MTOK // cache read
          + usage.outputTokens() * OUTPUT_PER_MTOK) / 1_000_000;
      IO.println("Request cost: $%.6f".formatted(cost));
  }
  ```

  ```php PHP
  const INPUT_PER_MTOK = 4.00; // Claude Opus 5.5
  const CACHE_READ_PER_MTOK = 0.20; // 0.05x the input price on Claude Opus 5.5; the multiplier differs by model
  const OUTPUT_PER_MTOK = 20.00;

  $client = new Client();
  $response = $client->messages->create(
      model: Model::CLAUDE_OPUS_5_5,
      maxTokens: 1024,
      messages: [['role' => 'user', 'content' => 'Hello, Claude']],
  );
  $usage = $response->usage;
  $cost = (
      $usage->inputTokens * INPUT_PER_MTOK
      + ($usage->cacheCreation?->ephemeral1hInputTokens ?? 0) * INPUT_PER_MTOK * 2.00 // 1-hour cache write
      + ($usage->cacheCreation?->ephemeral5mInputTokens ?? 0) * INPUT_PER_MTOK * 1.25 // 5-minute cache write
      + ($usage->cacheReadInputTokens ?? 0) * CACHE_READ_PER_MTOK // cache read
      + $usage->outputTokens * OUTPUT_PER_MTOK
  ) / 1_000_000;
  printf("Request cost: \$%.6f\n", $cost);
  ```

  ```ruby Ruby
  INPUT_PER_MTOK = 4.00 # Claude Opus 5.5
  CACHE_READ_PER_MTOK = 0.20 # 0.05x the input price on Claude Opus 5.5; the multiplier differs by model
  OUTPUT_PER_MTOK = 20.00

  client = Anthropic::Client.new
  response = client.messages.create(
    model: Anthropic::Model::CLAUDE_OPUS_5_5,
    max_tokens: 1024,
    messages: [{ role: "user", content: "Hello, Claude" }]
  )
  usage = response.usage
  cost = (
    usage.input_tokens * INPUT_PER_MTOK +
    usage.cache_creation&.ephemeral_1h_input_tokens.to_i * INPUT_PER_MTOK * 2.00 + # 1-hour cache write
    usage.cache_creation&.ephemeral_5m_input_tokens.to_i * INPUT_PER_MTOK * 1.25 + # 5-minute cache write
    usage.cache_read_input_tokens.to_i * CACHE_READ_PER_MTOK + # cache read
    usage.output_tokens * OUTPUT_PER_MTOK
  ) / 1_000_000
  puts format("Request cost: $%.6f", cost)
  ```

  ```rust Rust
  const INPUT_PER_MTOK: f64 = 4.00; // Claude Opus 5.5
  // 0.05x the input price on Claude Opus 5.5; the multiplier differs by model
  const CACHE_READ_PER_MTOK: f64 = 0.20;
  const OUTPUT_PER_MTOK: f64 = 20.00;

  let client = Client::from_env()?;
  let question = MessageParam::user("Hello, Claude");
  let params = MessageCreateParams::builder()
      .model(Model::ClaudeOpus5_5)
      .max_tokens(1024)
      .messages([question])
      .build();
  let usage = client.messages().create(params).await?.usage;

  let cache_writes = usage.cache_creation.as_ref();
  let writes_1h = cache_writes.map_or_default(|writes| writes.ephemeral_1h_input_tokens);
  let writes_5m = cache_writes.map_or_default(|writes| writes.ephemeral_5m_input_tokens);
  // 1-hour cache writes bill at 2x the input price, 5-minute at 1.25x;
  // reads at the cache-read price.
  let cost = (usage.input_tokens as f64 * INPUT_PER_MTOK
      + writes_1h as f64 * INPUT_PER_MTOK * 2.0
      + writes_5m as f64 * INPUT_PER_MTOK * 1.25
      + usage.cache_read_input_tokens.unwrap_or(0) as f64 * CACHE_READ_PER_MTOK
      + usage.output_tokens as f64 * OUTPUT_PER_MTOK)
      / 1_000_000.0;
  println!("Request cost: ${cost:.6}");
  ```
</CodeGroup>

**What to check.**

* **Cache-read share.** In agent loops most input tokens should be cache reads. If `cache_read_input_tokens` is small next to `input_tokens` plus `cache_creation_input_tokens`, check that caching is engaged and that the prefix stays the same between requests.
* **Advisor tool and compaction.** When the [advisor tool](https://platform.claude.com/docs/en/agents-and-tools/tool-use/advisor-tool#usage-and-billing) or [compaction](https://platform.claude.com/docs/en/build-with-claude/compaction-threshold#understanding-usage) is enabled, some tokens are reported only in `usage.iterations` and not in the top-level totals. Sum over `usage.iterations` instead, and price `advisor_message` entries at the advisor model’s rates.

The following table lists the levers in the order to try them. The figures come from Anthropic’s tests, launch posts, and published prices and speeds:

| Lever | Saving | Quality cost | Latency | Where |
| ----- | ----- | ----- | ----- | ----- |
| Prompt caching | Cost cut by a factor of 4.8 to 7.2 on a research agent, and by 83% to 86% on a small triage agent | None | Faster | [Cache repeated context](https://platform.claude.com/docs/en/about-claude/models/optimizing-for-cost-and-intelligence#cache-repeated-context) |
| 1-hour cache duration | With 1 turn in 10 after a pause, the 5-minute default cost 54% more; with 1 in 20, about the same | None | On earlier models, stayed warm after a pause<sup>[16](https://platform.claude.com/docs/en/about-claude/models/optimizing-for-cost-and-intelligence#refs)</sup> | [Pick the cache duration](https://platform.claude.com/docs/en/about-claude/models/optimizing-for-cost-and-intelligence#pick-the-cache-duration) |
| Input trimming | A further 21% to 26% off a small triage agent’s bill | With tool search, accuracy in the same range as without<sup>[27](https://platform.claude.com/docs/en/about-claude/models/optimizing-for-cost-and-intelligence#refs)</sup> | Neutral | [Trim input and context tokens](https://platform.claude.com/docs/en/about-claude/models/optimizing-for-cost-and-intelligence#trim-input-and-context-tokens) |
| Tool search | 45% with 500 tool definitions attached; 20% from deferring a GitHub MCP server’s toolset | None for tools the task never needs | Neutral | [Trim input and context tokens](https://platform.claude.com/docs/en/about-claude/models/optimizing-for-cost-and-intelligence#trim-input-and-context-tokens) |
| Data files through code execution | 92% on a data task of 25 questions, with prompt caching off | A gain: 25 of 25 correct instead of 7 | Faster | [Trim input and context tokens](https://platform.claude.com/docs/en/about-claude/models/optimizing-for-cost-and-intelligence#trim-input-and-context-tokens) |
| Batch API | 50% | None | Results within 24 hours | [Batch work that can wait](https://platform.claude.com/docs/en/about-claude/models/optimizing-for-cost-and-intelligence#batch-work-that-can-wait) |
| Prompt audit against the current model | 14% on both model upgrades tested | None; a gain on one | Faster (fewer tool rounds) | [Audit prompts against the current model](https://platform.claude.com/docs/en/about-claude/models/optimizing-for-cost-and-intelligence#audit-prompts-against-the-current-model) |
| Upgrade the model | On this page’s upgrades, up to 40% less on typical workloads and up to 87% less per solved task on a coding benchmark; two cost more in some tests | None on SWE-bench Pro or Terminal-Bench 3, a gain on most; a lower score on one research benchmark for Claude Fable 5.2 | Neutral | [Upgrade the model](https://platform.claude.com/docs/en/about-claude/models/optimizing-for-cost-and-intelligence#upgrade-the-model) |
| Lower effort | On long coding tasks, `medium` cost about 30% to 52% less than `high`, and `low` about two thirds less | Up to 34 points lower, depending on the task and the model; 3.3 on one research agent | Faster | [Tune effort](https://platform.claude.com/docs/en/about-claude/models/optimizing-for-cost-and-intelligence#tune-effort) |
| Re-run failures | About 40% less than running everything at `high`, at the same pass rate or slightly better | None | A second attempt on the tasks that fail | [Re-run failures at higher effort](https://platform.claude.com/docs/en/about-claude/models/optimizing-for-cost-and-intelligence#re-run-failures-at-higher-effort) |
| Ask for shorter answers | About 13% less, from 39% fewer output tokens | None | Faster | [Set budgets and output caps](https://platform.claude.com/docs/en/about-claude/models/optimizing-for-cost-and-intelligence#set-budgets-and-output-caps) |
| Raise `max_tokens` | None: cost per solved task did not rise at 64,000 | A gain: up to 57 points more tasks solved at 64,000 on one coding benchmark; none on another | Neutral | [Set budgets and output caps](https://platform.claude.com/docs/en/about-claude/models/optimizing-for-cost-and-intelligence#set-budgets-and-output-caps) |
| Advisor | None: about 2.1 times the cost of the model alone, on a coding benchmark | On coding, a small gain that may be chance; on chart reading, a loss | About 1.4 extra calls per attempt, on coding | [Advisor strategy](https://platform.claude.com/docs/en/about-claude/models/optimizing-for-cost-and-intelligence#advisor-strategy-escalate-hard-decisions) |
| Orchestrator | With subagents on the next model down, about a third less than the orchestrator’s model alone at its default effort, on work larger than one context window; on routine work, measure first | No measurable loss on that work | Up to 25 subagents at a time | [Orchestrator strategy](https://platform.claude.com/docs/en/about-claude/models/optimizing-for-cost-and-intelligence#orchestrator-strategy-delegate-bulk-work) |
| Fast mode | None: twice the standard token prices | None | Up to 2.5x higher output tokens per second | [Show the model elapsed time](https://platform.claude.com/docs/en/about-claude/models/optimizing-for-cost-and-intelligence#show-the-model-elapsed-time) |

### Automate the search with the Claude API skill

Run the [Claude API skill](https://platform.claude.com/docs/en/agents-and-tools/agent-skills/claude-api-skill)’s `cost-optimize` command before you search for savings. It profiles where your tokens go and applies the levers in order, caching first:

Let Claude Code find savings for you

```text
/claude-api cost-optimize
```

Then run the `hillclimb` command in the directory that holds your evaluation:

Let Claude Code run the search for you

```text
/claude-api hillclimb
```

Anthropic measured the first lever of `cost-optimize` and two searches on tau2-bench retail<sup>[24](https://platform.claude.com/docs/en/about-claude/models/optimizing-for-cost-and-intelligence#refs)</sup>, all on earlier models. The cache breakpoints that `cost-optimize` produced cut cost per task, and the pass rate fell by less than the spread of identical runs.

A search found a cheaper configuration by lowering effort and moving down a model tier. Its pass rate stayed inside the band set before the search by a fraction of a task, and ended below the stricter floor the search used for its own verdicts. A second search, started from the lower-cost model at its default effort, kept nothing. Reference 24 has the figures and what each search cost to run.

The following chart plots every step of the first search:

<Frame caption="One search on earlier models, step by step. The effort and model changes produced the savings; the prompt edits brought no durable gain.">
  ![Scatter chart, tau2-bench retail: each search step from Claude Opus 5; Sonnet 5 at low is 61% cheaper within 2 points](https://platform.claude.com/docs/images/cost-intel/hillclimb.svg)
</Frame>

Two settings determine whether you can trust the search’s answer:

* **Hold out a split the search never reads.** The search judges adoption there, so confirmation catches a change that fits only the tasks the search saw, as it did the prompt edits (reference 24).
* **Repeat the baseline before the first change.** Identical runs of one starting configuration differed by several tasks in these measurements (reference 24). The repeats give the search’s adoption gate a noise bar.

## Benchmarks referenced

Except where a reference says otherwise, measurements are Anthropic-internal runs of these benchmarks. Unless noted, costs are USD at the list prices in effect when each benchmark ran; Claude Sonnet 5 figures use $2 USD and $10 USD per million input and output tokens. Claude Sonnet 5.5 figures from the September 24, 2026, runs use the same input and output prices and its current cache-read price, $0.10 USD per million tokens, rather than its launch price of $0.20 USD, applied to each run’s recorded token counts. Those runs used a pre-release build of Claude Sonnet 5.5, and no attempt in them was answered by a fallback model. Charts labeled “notional USD” price each request’s token counts at those rates rather than reporting invoices.

Many of these benchmarks are public, so models might have seen their tasks in training. That can raise scores and change costs by different amounts for different models and settings. Treat the comparisons on this page as a guide, and confirm them on your own tasks. Reference 3 describes a check for recall on SWE-bench Pro.

1. **WideSearch:** Wong et al., “WideSearch: Benchmarking Agentic Broad Info-Seeking,” arXiv:2508.07999, 2025. Broad web-research tasks graded on a many-row table’s completeness and accuracy; 200 problems, 3 runs per configuration, run August 1 to 2, 2026. With Claude Fable 5 on this benchmark, DeepWideSearch (reference 6), BrowseComp (reference 4), and GDPval (reference 2), `low` effort gave up 1 to 3 points for a third to a half off the cost per task, `medium` matched the default’s accuracy at about 70% to 87% of its cost, and the default bought nothing measurable over `medium` on any of the four. The cost-concentration chart is a separate 20-problem run, 3 runs per problem, run August 3 to 4, 2026, costed from per-request billing records. It covers 59 of the 60 runs. The sixtieth, billed $10.91 USD of the $432.31 USD total, has no cost recorded with its result and is not included.

2. **GDPval:** OpenAI, “GDPval: Evaluating AI Model Performance on Real-World Economically Valuable Tasks,” 2025. Knowledge-work deliverables graded against task rubrics; a 210-task run of the released gold set, one attempt per task, run August 2, 2026. A Claude model grades, so absolute scores may differ from published results.

3. **SWE-bench Pro:** Scale AI, “SWE-Bench Pro: Can AI Agents Solve Long-Horizon Software Engineering Tasks?”, 2025.

   * **What was measured:** A 482-problem subset selected for compatibility with Anthropic’s evaluation harness; scores are not comparable to the public leaderboard. They are also not comparable to the SWE-bench Pro results in the Claude Opus 5.5 system card, which come from runs at `max` effort on a different problem set.
   * **How priced:** Costs on this subset are priced as a customer’s organization is metered: each request’s prior prompt as a cache read and its new tokens as a 5-minute cache write, from the runs’ own usage records, checked against a customer ledger.
   * **Claude Opus 5.5 runs:** Claude Opus 5.5 figures average two runs at `low`, `medium` (its default), and `high`, and use one run at `xhigh`, all run September 19 to 20, 2026, with the same 16,384-token cap per turn as the August Claude Opus 5 runs; the cap cut off 2 `xhigh` attempts and none at other settings. Measured against `high`, Claude Opus 5.5 scored about 2.5 points lower at its default, `medium`, for about 70% of the cost per task, and about 8 points lower at `low` for about a third of the cost; `xhigh` scored about 1.4 points higher for 2.5 times the cost of `high`. The ratios come from unrounded costs.
   * **The 478 problems:** The Opus 5.5 runs used a version of the benchmark whose grading containers can reach only internal package mirrors. That version drops one problem whose test needs a live website, and on three more the reference solution fails there, so Opus 5.5 comparisons, and the Claude Fable 5.1 figures set beside them, use the remaining 478 problems.
   * **Recall:** SWE-bench Pro is public, and models can reproduce parts of its tasks from training. A model judge found strong signs of recall on some of the problems. On the subset without those problems, Anthropic recounted the cost and score comparisons in [Why caching comes first](https://platform.claude.com/docs/en/about-claude/models/optimizing-for-cost-and-intelligence#why-caching-comes-first), [Compare models](https://platform.claude.com/docs/en/about-claude/models/optimizing-for-cost-and-intelligence#compare-models-on-cost-per-task), and [Tune effort](https://platform.claude.com/docs/en/about-claude/models/optimizing-for-cost-and-intelligence#tune-effort). It also recounted the table in [Upgrade the model](https://platform.claude.com/docs/en/about-claude/models/optimizing-for-cost-and-intelligence#upgrade-the-model) and the re-run policies in [Re-run failures at higher effort](https://platform.claude.com/docs/en/about-claude/models/optimizing-for-cost-and-intelligence#re-run-failures-at-higher-effort). Every comparison kept its direction, and every tie stayed a tie. Score gaps moved by less than 2 points, and no cost ratio changed by more than 11% of its value. Models might have seen the unflagged problems too, so the recount doesn’t rule out an effect of recall.
   * **Claude Sonnet 5.5 runs:** Claude Sonnet 5.5 ran the same version of the benchmark: two runs at its default, `high`, and two at `medium`, all on September 24, 2026, with the same 16,384-token cap per turn, which cut off none of its attempts. Its figures use the 478 problems, and so do the Claude Sonnet 5 figures set beside them, counted over those problems from their August runs.
   * **Claude Opus 5 runs:** The Claude Opus 5 SWE-bench Pro figures in [Upgrade the model](https://platform.claude.com/docs/en/about-claude/models/optimizing-for-cost-and-intelligence#upgrade-the-model) and in this reference average two runs at its default effort and use one run at `low`, all run August 4, 2026.
   * **Advisor, Claude Sonnet 5 pairings:** The Claude Sonnet 5 executor pairings with a Claude Opus 5 advisor behind the consult-rate examples in [Advisor strategy](https://platform.claude.com/docs/en/about-claude/models/optimizing-for-cost-and-intelligence#advisor-strategy-escalate-hard-decisions) ran on this subset through the same test setup: the pairing at the default effort was run twice (August 7 and August 8, 2026, a run and an exact replication), the low-effort pairing once (August 8, 2026), and, ten days later, Claude Sonnet 5 alone twice at its default effort (77.4%, the baseline for both pairings).
   * **Advisor, Claude Sonnet 5.5 consult check:** The Claude Sonnet 5.5 consult check cited in [Advisor strategy](https://platform.claude.com/docs/en/about-claude/models/optimizing-for-cost-and-intelligence#advisor-strategy-escalate-hard-decisions) ran one attempt on each of 20 of the 478 problems, on September 24, 2026, with a Claude Opus 5.5 advisor through the advisor tool. Four configurations ran: `high` and `xhigh`, each with and without the advisor tool documentation’s suggested system prompt for coding tasks. At its default effort, `high`, Claude Sonnet 5.5 did not consult the advisor on any of the 20 problems, with or without the prompt. At `xhigh`, it consulted on 3 of the 20 problems without the prompt and 4 with it, each time on its attempts with the most turns.
   * **Escalation figures:** Escalation figures come task by task from the Opus 5.5 runs: `low` first, then `high` on its failures, solved 96.4% to 97.5% across run pairings for about $0.17 USD; `medium` first, 96.0% to 97.1% for about $0.24 USD; `high` re-run on its own failures, 96.9% for $0.31 USD; everything at `high`, 94.8% to 95.8% for $0.29 USD.
   * **Compare models:** The Claude Fable 5.1 figure in [Compare models](https://platform.claude.com/docs/en/about-claude/models/optimizing-for-cost-and-intelligence#compare-models-on-cost-per-task) comes from one run on the same subset at the default effort, run August 26, 2026: counted over the 478 problems, it solved 92.3% for $1.19 USD per solved task. That section’s chart and its table’s Claude Opus 5.5 and Claude Sonnet 5.5 figures pool the two runs at each setting plotted, all counted over the 478 problems: Claude Opus 5.5 at `low`, `medium`, and `high`, and Claude Sonnet 5.5 at `medium` and `high`. Claude Fable 5.2 figures are one run each at `low` and at `high` (its default on the Messages API), both with the same 16,384-token cap per turn, which cut off 8 of the 463 `high` attempts and none at `low`; cut-off attempts count as failures. One more `high` attempt was stopped by a safety monitor in the evaluation environment before it finished and also counts as a failure, although the changes it had made by then passed the tests; leaving it out would give 96.5% for `high`. Those runs used a version of the benchmark whose grading containers have no network access. Of the 478 problems used for the Opus 5.5 comparisons, the reference solution fails without network access on 15, so the Fable 5.2 comparisons use the remaining 463. In those comparisons, the Claude Opus 5.5 figures are the same runs counted over the 463 problems: two runs each at `medium` and `high`, and one at `xhigh`. The Claude Fable 5.1 and Claude Opus 5.5 figures set beside them were graded with network access, so only the problem set is matched, not the grading setup. Claude Fable 5.2’s costs use the metering described under How priced, applied to each attempt’s token totals rather than to each request separately, so they are estimates.
   * **Compare models, work per task:** In those figures, Claude Opus 5.5 at `low` did less work on each task than Claude Sonnet 5.5 at its default: a little over half of Sonnet 5.5’s output tokens and a little over a third of its cache reads. At their defaults, Opus 5.5 at `medium` solved about 5 percentage points more than Sonnet 5.5 for about twice the cost. At that setting it did slightly more work per task than Sonnet 5.5.
   * **Upgrade the model, runs:** The Claude Fable 5 point in Upgrade the model pools three runs at the default effort, run August 26, 2026, priced as a customer’s organization is metered. The upgrade ladder counts every model over the 478 problems, each at its shipped defaults. It uses one run per model except Opus 5, Opus 5.5, Sonnet 5, and Sonnet 5.5 (two runs each) and Fable 5 (the three runs described above). The Opus 4.7, Opus 4.8, Sonnet 4.6, and Sonnet 5 runs ran August 17 to 19, 2026, and the Opus 5 runs on August 4, all in one harness and organization; the Opus 5.5 and Sonnet 5.5 runs are the ones described earlier in this reference.
   * **Upgrade the model, cost per solved task:** Claude Opus 5 costs 21% more per solved task than Claude Opus 4.8 when those Claude Opus 5 runs are compared with one Claude Opus 4.8 run at its shipped defaults from the August 17 to 19 series, counted over the same 478 problems; the chart’s SWE-bench Pro panel shows neither Claude Opus 4.7 nor Claude Opus 4.8. In the same measurements, priced as a customer is billed, Claude Opus 5 solves 12 more points of tasks than Claude Opus 4.8 at that 21% more per solved task, Claude Opus 4.8 solves the same share of tasks as Claude Opus 4.7 for 14% less per solved task, and Claude Opus 5 at `low` effort beats Claude Opus 4.8’s default on this benchmark for about 30% of its cost per solved task.
   * **Upgrade the model, prices:** Claude Sonnet 5’s saving over Claude Sonnet 4.6 in Upgrade the model comes from its lower per-token price, which more than offsets the extra tokens it uses per task. Claude Sonnet 5.5 charges the same as Claude Sonnet 5 for everything but cache reads, which cost half as much. Claude Opus 5.5’s token prices are lower than Claude Opus 5’s, most of all for cache reads. Like Claude Sonnet 5, the frontier tier gained through price: most of Claude Fable 5.1’s saving is the lower cache-read price.
   * **Cost without caching, priced from recorded token counts:** Anthropic re-priced the recorded token counts of the Claude Opus 5.5 and Claude Sonnet 5.5 runs, over the 478 problems, for the caching factors in [Why caching comes first](https://platform.claude.com/docs/en/about-claude/models/optimizing-for-cost-and-intelligence#why-caching-comes-first).
   * **The factors, by model:** Each factor is the token cost with every input token at the input price, output tokens unchanged, divided by the cost priced as a customer’s organization is metered: for Claude Opus 5.5, 3.3 at `medium`, 2.4 at `low`, 3.8 at `high`, and 5.4 at `xhigh` (one run); for Claude Sonnet 5.5, with cache reads at $0.10 USD per million tokens, 3.1 at `high` and 2.4 at `medium`, or 2.8 at `high` at the launch price of $0.20 USD. A task’s first request is priced as a cache write.

4. **BrowseComp:** Wei et al., “BrowseComp: A Simple Yet Challenging Benchmark for Browsing Agents,” OpenAI, 2025. Effort figures use a 500-problem cut, one to three runs per setting, run August 3, 2026, with the default point pooling two runs from July 26 to 27, 2026. The measurement of routine work with a long cost tail in [Orchestrator strategy](https://platform.claude.com/docs/en/about-claude/models/optimizing-for-cost-and-intelligence#orchestrator-strategy-delegate-bulk-work) uses 10 problems that the model reliably solved on its own when the protocol was fixed, from a 26-problem slice, 50 delegated runs (5 per problem; August 1 to 2, 2026) and 70 runs of the model alone (50 from August 2 to 3, 2026; 20 archived from July 12 to 13 and August 1, 2026), $6.45 USD compared with $11.99 USD per run in expectation; delegated figures carry a measurement band of about 20%. The 10 problems are those on which the delegated configuration, a Claude Fable 5 orchestrator with one Claude Sonnet 5 worker, was right in all 5 runs and Claude Fable 5 alone in both archived runs; the delegated runs are those same runs, and only Claude Fable 5 alone was run again on the ten. Over its 70 runs, archived and new, Claude Fable 5 alone was right in 68. On those problems the delegated configuration cost about half as much as Claude Fable 5 alone on average (the $6.45 USD and $11.99 USD given earlier) and about a third as much at the 90th percentile ($12 USD compared with $33 USD per run), and its most expensive run cost $42 USD compared with $84 USD; that $84 USD run was also wrong. On the full, harder BrowseComp set, Claude Fable 5 alone reached the accuracy of the orchestrator configuration measured on that set at 22% to 30% lower cost.

5. **Agent-architecture scaling:** Kim et al., “Towards a Science of Scaling Agent Systems,” arXiv:2512.08296, 2025. Independent external study, cited only for the direction of the finding on when delegation does not pay, not for any figure.

6. **DeepWideSearch:** “DeepWideSearch: Benchmarking Depth and Width in Agentic Information Seeking,” arXiv:2510.20168, 2025. The 220 questions span 15 domains, each combining many-row collection with multi-hop retrieval; measured on the benchmark’s standing row set, 3 runs per configuration, run August 2, 2026 (the single-worker team point ran July 26 to 27, 2026). With Claude Fable 5, `low` effort matched an orchestrator with a Claude Sonnet 5 worker at 29% lower cost, and took 4.5 minutes per problem, compared with 7.9 minutes at the default.

7. **DeepResearch Bench II:** Li et al., “DeepResearch Bench II: Diagnosing Deep Research Agents via Rubrics from Expert Report,” arXiv:2601.08536, 2026.

   * **What was measured:** Its 132 research tasks across 22 domains are graded against expert-derived binary rubrics. Measured November 3, 2026, on a 50-task subset drawn from all its themes, half in English and half in Chinese, one attempt per task, 3 runs per setting: Claude Sonnet 5.5 at `high`, Claude Opus 5.5 at `medium`, and Claude Fable 5.1 and Claude Fable 5.2 at `low`, `medium`, and `high`. Every setting ran on the Messages API with adaptive thinking, and the three released models with the production safety classifiers on. Claude Fable 5.2 was run before its release, on 46 of the 50 tasks, without the four biology tasks.
   * **Tools:** The agent used search and fetch tools that the evaluation harness hosts over an Anthropic web index with nothing dated after March 17, 2026, and had no shell. A search query over 120 characters was cut at the last whole word, and the agent was told so: 57% to 59% of searches on Claude Fable 5.2, 49% on Claude Sonnet 5.5, and 26% to 31% in the other settings. Within a task, Claude Fable 5.2’s runs with more cut searches did not score lower. Further runs of Claude Fable 5.2 and Claude Opus 5.5 followed on November 6 and 7, 2026, three per model in each of two sets. The tool cut longer queries as before in one set and refused them in the other. On the 43 tasks scored in both sets, Claude Fable 5.2 at `high` scored 0.9 points below Claude Opus 5.5 with the cut (95% interval 1.0 above to 2.7 below). That interval includes the 1.9-point gap measured on November 3, on 44 tasks. With refusal it scored 1.9 points below (0.0 to 3.7). That gap was 1.0 points larger than with the cut (0.8 smaller to 2.8 larger), not a measurable change. About a quarter of fetches returned an error. Each task’s source article and the benchmark’s own paper and dataset were filtered out.
   * **How scored:** Claude Opus 4.6 judges under the benchmark’s rubric protocol; the original uses a different judge, and an Anthropic judge may favor the house style. Scores are means over the 44 tasks that every setting answered and the judge fully graded. The other six: four biology tasks that Claude Sonnet 5.5 answered in every run, and on which the safety classifiers stopped every attempt of Claude Fable 5.1 (36) and 11 of Claude Opus 5.5’s 12; one task, a survey of computer security research, on which the classifiers stopped one attempt of Claude Fable 5.1 at `low` and two of Claude Fable 5.2’s three at `high`; and one on which a safety check that Anthropic adds to its own evaluations stopped one attempt of Claude Sonnet 5.5.
   * **Scores:** On the 44 tasks, and on all 50, with a refused or stopped attempt counted as 0 and one answered attempt that the judge did not fully grade kept at its partial score: Claude Sonnet 5.5, 57.2% and 56.8%; Claude Opus 5.5, 59.6% and 54.6%; Claude Fable 5.1, 60.2% and 54.7% at `low`, 62.1% and 56.6% at `medium`, and 62.5% and 57.0% at `high`. Claude Fable 5.2, on the 44 tasks: 54.5% at `low`, 55.0% at `medium`, and 57.7% at `high`. Task-by-task differences on the 44 tasks, taken before rounding, with 95% intervals: Claude Fable 5.1 at `high` over `low`, 2.3 points (1.3 to 3.3); Claude Opus 5.5 over Claude Sonnet 5.5, 2.4 (1.0 to 3.8); Claude Fable 5.1 at `high` over Claude Opus 5.5, 2.8 (1.4 to 4.3), and over Claude Sonnet 5.5, 5.2 points (4.0 to 6.5); Claude Fable 5.1 at `medium` over `low`, 1.9 (0.6 to 3.1); Claude Fable 5.2 at `high` over `low`, 3.3 (1.7 to 4.9), and at `medium` over `low`, 0.6 (-0.6 to 1.8); Claude Fable 5.2 at `high` over Claude Sonnet 5.5, 0.5 (-1.2 to 2.2), and over Claude Opus 5.5, -1.9 (-3.6 to -0.2); Claude Fable 5.2 over Claude Fable 5.1, -5.8 (-8.0 to -3.5) at `low`, -7.0 (-9.3 to -4.8) at `medium`, and -4.7 (-6.4 to -3.1) at `high`. On all 50 tasks: Claude Opus 5.5 over Claude Sonnet 5.5, -2.2 (-7.6 to 3.2); Claude Fable 5.1 at `high` over Claude Sonnet 5.5, 0.2 (-5.5 to 5.9).
   * **How priced:** Each cost per task is the model’s own tokens at list prices, from the attempts’ usage records, over all 50 tasks and every attempt, averaged over the three runs: $1.11 USD on Claude Sonnet 5.5, $1.61 USD on Claude Opus 5.5, and $3.55 USD, $4.44 USD, and $5.69 USD on Claude Fable 5.1. Claude Fable 5.2’s costs are over its 46 tasks: $1.49 USD, $2.16 USD, and $4.82 USD; over the same 46 tasks the other five settings cost $1.13 USD, $1.69 USD, $3.85 USD, $4.82 USD, and $6.18 USD. On the four biology tasks, each Claude Fable 5.1 attempt was stopped at its first request, and attempts cost about a cent on average on Claude Fable 5.1 and $0.74 USD on Claude Opus 5.5. On the 44 tasks alone the costs are $1.13 USD, $1.68 USD, $3.85 USD, $4.77 USD, and $6.10 USD, and $1.50 USD, $2.20 USD, and $4.86 USD on Claude Fable 5.2. The cost comparisons in [Compare models](https://platform.claude.com/docs/en/about-claude/models/optimizing-for-cost-and-intelligence#compare-models-on-cost-per-task) (1.5, 4.3, and 2.9 times; 61%, 54%, and 20% less than Claude Fable 5.1 at `low`, `medium`, and `high`) and in [Tune effort](https://platform.claude.com/docs/en/about-claude/models/optimizing-for-cost-and-intelligence#tune-effort) (3.2 times) are on those 44 tasks, like the scores beside them. Costs cover model tokens only; the harness’s tools add no charges. The agent made 12 to 33 searches per task, refused attempts counted.
   * **Charts:** The caching chart and the effort chart show runs from October 22, 2026, of Claude Fable 5.1, Claude Opus 5.5, and Claude Sonnet 5.5 at the same effort levels. The caching chart re-prices those runs’ requests with every input token at the uncached rate. The evaluation harness set the cache breakpoints.
   * **Comparability:** These scores are not comparable with the benchmark’s leaderboard.

8. **Internal defect-search benchmark:**

   * **What was measured:** Anthropic-internal, for work larger than one context window: a corpus of about 22 million tokens from 14 public Python package sources, in 201 parts, with 130 planted defects and deterministic grading. Ten runs per configuration, on [Claude Managed Agents](https://platform.claude.com/docs/en/managed-agents/overview): 51 of the 170 on October 27 to 29, 2026, 69 on November 2 to 3, 2026, and Claude Fable 5.2’s 50 on November 3 to 4, 2026, before its release.
   * **Configurations:** Alone, each model ran one session per part, each session given the findings so far: Claude Fable 5.2, Claude Fable 5.1, and Claude Opus 5.5 at `low`, `medium`, and `high`, and Claude Sonnet 5.5 and Claude Haiku 5.5 at each model’s default (`high` and `medium`). With subagents, Claude Fable 5.2, Claude Fable 5.1, or Claude Opus 5.5 ran at `high` as the orchestrator, through [multiagent orchestration](https://platform.claude.com/docs/en/managed-agents/multiagent-orchestration) (the `multiagent_20261001` type): one predefined agent as the subagent, at its model’s default effort, called once for each part, up to 25 at a time, with inline agents and dynamic workflows turned off. Every configuration ended with one more session, without subagents, that assembled the findings. Thinking ran at the platform’s default: on, with the model choosing when to think.
   * **Tools:** Every agent used the benchmark’s own shell and file tools, in an isolated virtual machine. Before any agent started, the evaluation removed installed copies of the corpus’s packages from that machine and checked that no connection from it succeeded.
   * **Results:** Mean F1 (range) and mean cost per run. Claude Haiku 5.5 alone: 0.577 (0.550 to 0.606), $25 USD. Claude Sonnet 5.5 alone: 0.760 (0.669 to 0.788), $103 USD. Claude Opus 5.5 alone at `low`: 0.489 (0.437 to 0.551), $38 USD; at `medium`: 0.827 (0.797 to 0.850), $200 USD; at `high`: 0.850 (0.829 to 0.876), $236 USD. Claude Fable 5.1 alone at `low`: 0.829 (0.807 to 0.841), $527 USD; at `medium`: 0.839 (0.817 to 0.856), $603 USD; at `high`: 0.847 (0.829 to 0.861), $716 USD. Claude Fable 5.2 alone at `low`: 0.866 (0.852 to 0.884), $357 USD; at `medium`: 0.877 (0.863 to 0.884), $378 USD; at `high`: 0.909 (0.896 to 0.925), $563 USD. Claude Opus 5.5 with Claude Sonnet 5.5 subagents: 0.831 (0.814 to 0.850), $139 USD; with Claude Haiku 5.5 subagents: 0.677 (0.640 to 0.718), $47 USD. Claude Fable 5.1 with Claude Sonnet 5.5 subagents: 0.825 (0.812 to 0.858), $172 USD; with Claude Haiku 5.5 subagents: 0.687 (0.660 to 0.723), $88 USD. Claude Fable 5.2 with Claude Sonnet 5.5 subagents: 0.833 (0.795 to 0.856), $165 USD; with Claude Haiku 5.5 subagents: 0.716 (0.683 to 0.773), $85 USD. Among the other models’ configurations that score above 0.80, every pair of ranges overlaps. Differences in mean F1, with 95% intervals: Claude Opus 5.5 with Claude Sonnet 5.5 subagents scored 0.4 points higher than Claude Opus 5.5 alone at `medium` (1.1 lower to 1.9 higher), 1.9 lower than alone at `high` (0.6 to 3.2), and 7.1 higher than Claude Sonnet 5.5 alone (4.6 to 9.7). Alone, Claude Opus 5.5 scored 2.3 points higher at `high` than at `medium` (0.7 to 3.9). Claude Fable 5.1 alone scored 1.8 points lower at `low` than at `high` (0.8 to 2.8); at `high` it scored 2.0 points higher than Claude Opus 5.5 alone at `medium` (0.7 to 3.4) and 0.3 lower than Claude Opus 5.5 alone at `high` (1.5 lower to 1.0 higher). With Claude Sonnet 5.5 subagents, Claude Fable 5.1 scored 0.6 points lower than Claude Opus 5.5 (1.9 lower to 0.6 higher). Against Claude Opus 5.5 alone at `medium` and at `high`, Claude Fable 5.2 alone scored higher at each level, differences taken before rounding: at `low`, by 3.9 points (2.4 to 5.3) and 1.6 (0.3 to 2.9), for 1.8 and 1.5 times the cost; at `medium`, by 5.0 (3.6 to 6.3) and 2.7 (1.5 to 3.8), for 1.9 and 1.6 times; at `high`, by 8.2 (6.8 to 9.6) and 5.9 (4.7 to 7.1), for 2.8 and 2.4 times. It scored higher than Claude Fable 5.1 alone at the same level: by 3.6 points at `low` (2.6 to 4.7), 3.8 at `medium` (2.8 to 4.8), and 6.1 at `high` (5.3 to 7.0), for 32%, 37%, and 21% less. It scored 4.3 points lower at `low` than at `high` (3.3 to 5.3), for 37% less. With Claude Sonnet 5.5 subagents, Claude Fable 5.2 scored 0.2 points higher than Claude Opus 5.5 (1.3 lower to 1.7 higher), for 19% more, and scored 3.2 points lower than Claude Fable 5.2 alone at `low` (1.8 to 4.7), 4.3 lower than at `medium` (3.0 to 5.7), and 7.5 lower than at `high` (6.1 to 9.0), for 54%, 56%, and 71% less. One run of Claude Fable 5.2 alone at `high` ended early, without a score, and was replaced. The Claude Opus 5.5 pairing cost 31% less than Claude Opus 5.5 alone at `medium` and 41% less than alone at `high`. Alone, Claude Opus 5.5 cost 15% less at `medium` than at `high`. All seven of November’s runs of Claude Sonnet 5.5 alone scored below October’s three (0.669 to 0.775, compared with 0.783 to 0.788); the cause is not known, and every run counts. Claude Fable 5.1 with Claude Haiku 5.5 subagents cost $85.77 USD per run in October and $89.06 USD in November.
   * **How priced:** The platform’s list cost of each run’s sessions: tokens with prompt caching, plus session runtime. Five of Claude Opus 5.5’s runs at `high` are priced only from their token counts, at 5-minute cache prices, because each ran partly with the 1-hour cache duration, whose cache writes cost more. Claude Fable 5.2’s own tokens are priced from their counts, at list prices with 5-minute cache writes; in its runs alone, the runtime of its sessions, under 0.2% of a run’s cost, is left out. The cost of an extra check on tool calls, part of the evaluation’s safety setup, is left out.

9. **GPQA Diamond:** Rein et al., “GPQA: A Graduate-Level Google-Proof Q\&A Benchmark,” 2023. The 198-question Diamond subset, model-graded against reference answers, advisor tokens metered per request. Claude Haiku 5.5 and Claude Sonnet 5.5, each alone and with a Claude Opus 5.5 advisor, and Claude Opus 5.5 alone ran two runs per configuration on October 7, 2026, all with [server-side fallback](https://platform.claude.com/docs/en/build-with-claude/refusals-and-fallback/server-side-fallback) off, at each model’s default effort, and with refusals counted as wrong. A platform safety check refused one biology question per run on Claude Haiku 5.5 and Claude Sonnet 5.5 alone, one in two runs on Haiku 5.5 with the advisor, none on Sonnet 5.5 with the advisor, and six per run on Opus 5.5, which scored 91% with them counted as wrong and 93.5% on the questions it answered. Claude Haiku 5.5 alone scored 85%, 6 points below Opus 5.5. The advisor configurations added the tool without a prompt asking for consultations, and neither executor called the advisor on any question. The pairings scored 0.5 points (Claude Haiku 5.5) and 1.0 points (Claude Sonnet 5.5) above the executor alone, both within run-to-run noise.

10. **DeepSWE:** Datacurve, “DeepSWE: Measuring Frontier Coding Agents on Original, Long-Horizon Engineering Tasks,” arXiv:2607.07946, 2026. The set has 113 original tasks across five languages with program-based verifiers. Pairings are two runs each, run August 7, 2026, with advisor tokens metered per request, and used a client-side advisor loop rather than the advisor tool, with identical accounting. Single-model effort sweeps are single runs priced from token counts, a cache-aware approximation. Costs per task are run totals divided by 113. On this benchmark a low-effort Claude Sonnet 5 executor with an advisor scored 23 points above the same executor alone.

11. **Internal agentic-coding benchmark:**

    * **What was measured:** Anthropic-internal: 370 repository tasks graded by the repositories’ own tests. The API figures were measured with a plain API agent and a 128,000-token output cap, one run per configuration: Opus 5 alone at the default effort August 9 to 10, 2026, and at `low` and `medium` August 10, 2026; Claude Fable 5.1 alone at five explicitly set effort values August 20, 2026 (the chart shows three of them); and the pairing August 24 to 25, 2026.
    * **August runs:** The August runs had five attempts per task for the pairing and the Claude Opus 5 control and one for the other points.
    * **How priced:** Costs are per attempt. Costs are priced as a customer’s organization is metered: each agent-loop request’s prior prompt as a cache read and its new tokens as a 5-minute cache write, from the runs’ own usage records, and each advisor call, which uses no cache, from its recorded tokens, all at list prices.
    * **Claude Opus 5.5 alone:** Claude Opus 5.5 alone ran on all 370 tasks, September 19 to 20, 2026: at its default effort (`medium`) and at `high` with five attempts per task, and at `low` and `xhigh` with one (369 of 370 scored at each, after a setup-check failure). Claude Opus 5.5 alone solved 74.8% of attempts at `low` for $0.35 USD per attempt, 86.6% at `medium` for $0.84 USD, 88.4% at `high` for $1.38 USD, and 91.1% at `xhigh` for $4.11 USD.
    * **Claude Opus 5.5 with a Claude Fable 5.1 advisor, runs:** The Claude Opus 5.5 executor at `high` with the released Claude Fable 5.1 as advisor (the August runs used a pre-release snapshot) ran five attempts per task on the same dates; one task failed its setup check, so 1,845 attempts were scored. The 279 attempts in which the advisor was turned away under load were re-run, and attempts whose consults timed out were kept, as in August.
    * **Claude Fable 5.1 and Claude Fable 5.2 alone:** For comparison, the released Claude Fable 5.1 alone at `high`, its default, scored 85.7% (317 of 370 tasks), one attempt per task on October 7, 2026. Claude Fable 5.2 alone ran on all 370 tasks, one attempt per task at `low`, `medium`, and `high` (369 of 370 scored at `medium`, after a setup-check failure).
    * **Consultations:** The August pairing averaged about two advisor consultations per attempt; the Claude Opus 5.5 pairing requested 1.39 and received 1.35.
    * **Claude Opus 5.5 with a Claude Fable 5.1 advisor, results:** The Claude Opus 5.5 pairing scored 90.1% at $2.92 USD per attempt: compared with Claude Opus 5.5 at its default, `medium`, that is 3.5 points for about 3.5 times the money. The latency cost is the consultations themselves: about one or two extra frontier-model calls per task, each on the task’s critical path. With the Claude Opus 5.5 executor, the advice saved almost no executor cost: $1.36 USD per attempt compared with $1.38 USD for Claude Opus 5.5 alone at `high`, while the consultations cost $1.55 USD.
    * **August pairing:** In August, with a Claude Opus 5 executor and a Claude Fable 5.1 advisor, the executor spent $1.26 USD less per attempt than Claude Opus 5 alone at its default, and the consultations cost $2.47 USD, so that saving paid for about half of the advice. That August pairing was the most accurate configuration measured at the time, at $6.21 USD per attempt.
    * **Claude Sonnet 5.5 alone, runs:** Claude Sonnet 5.5 alone ran on all 370 tasks on September 24, 2026, at its default effort (`high`) and at `medium`, one attempt per task, with the same 128,000-token output cap, which cut off none of its attempts. All 370 were scored at `medium`, and 369 of 370 at `high`, after a setup-check failure. Its costs are priced as a customer’s organization is metered.
    * **Claude Sonnet 5.5 alone, results:** With no advisor, Claude Sonnet 5.5 scored 77.8% at its default, `high`, for $0.33 USD per attempt, about 9 points below Claude Opus 5.5 at its default for about two fifths of the cost; at `medium`, it scored 62.7% for $0.16 USD. At `medium`, Claude Sonnet 5.5 scored about 15 points lower than at its default, `high`, for about 48% of the cost per attempt.
    * **Compare models:** In [Compare models](https://platform.claude.com/docs/en/about-claude/models/optimizing-for-cost-and-intelligence#compare-models-on-cost-per-task), Claude Opus 5.5 at its default cost under two thirds as much per attempt as Claude Fable 5.2 at `medium`, which is a single run. At `low`, Fable 5.2 also scored 88.9% for $1.05 USD per attempt. At `high`, its default on the Messages API, it scored 93.5% for $5.39 USD per attempt.

12. **Internal repository-task benchmark (cap measurement):**

    * **What was measured:** A separate Anthropic-internal set of about 130 repository tasks, run August 20, 2026 (Claude Fable 5.1) and September 19, 2026 (Claude Opus 5.5, at its default effort, `medium`), with a plain API agent loop, one attempt per task. The Claude Fable 5.2 runs used the same loop, one attempt per task; in them, as in the Claude Opus 5.5 runs, a turn that reached the cap ended its attempt.
    * **How priced:** Cost per solved task is priced as a customer is billed, with a 5-minute prompt cache, for Claude Fable 5.1, and at list prices from the token counts its runs recorded for Claude Opus 5.5.
    * **Claude Fable 5.1 and Claude Fable 5.2 runs:** The Claude Fable 5.1 runs are 135 tasks per cap at the default effort set explicitly. The Claude Fable 5.2 runs are 134 tasks per cap at `high`, its default on the Messages API, set explicitly; one task was withdrawn from the set after the Claude Fable 5.1 and Claude Opus 5.5 runs. One further task failed the benchmark’s own check of its reference solution before the model started, in every run, so it is left out and 133 tasks are scored per cap. The 16,384-token figure averages two runs (19.5% and 21.1%); the 64,000 and 128,000 figures are single runs (77.4% and 78.2%). At 64,000, one task failed that check on its first run and was run again; it passed the check and is scored. No Fable 5.2 attempt at 16,384 or 64,000 drew a safety refusal. At 128,000, one attempt drew a safety refusal and one was stopped by a safety monitor in the evaluation environment before it finished; both count as failures. The changes the stopped attempt had made by then passed the tests; leaving it out would give 78.8% at 128,000. The Claude Fable 5.2 and Claude Opus 5.5 costs in the table price each attempt’s recorded token usage at the model’s list prices. The two models’ results were scored by different versions of the benchmark’s grading code.
    * **Claude Opus 5.5 runs:** The Claude Opus 5.5 16,384-token figure averages two runs (134 and 135 tasks scored), and its 64,000 and 128,000 figures are single runs (135 tasks each); two attempts in each 16,384-token run and one in each of the 64,000- and 128,000-token runs ended in a safety refusal and count as failures. Claude Opus 5.5 solved 57.6% at 16,384 (58.2% and 57.0%), 75.6% at 64,000, and 68.9% at 128,000. None of its attempts was cut off at 64,000 or 128,000, so the cap does not explain the difference between those two runs.
    * **Attempts the cap ended:** Only 1 of the 66 Claude Opus 5.5 attempts that the 16,384-token cap ended, and 9 of the 117 Claude Fable 5.1 attempts, still passed. So did 20 of the 226 Claude Fable 5.2 attempts.
    * **Cost per attempt:** Cost per attempt was $3 USD at 16,384 and $4 USD at 64,000 for Claude Opus 5.5, at list prices, and $8 USD and $13 USD for Claude Fable 5.1, as a customer is billed. It was $6 USD and $19 USD for Claude Fable 5.2, at list prices.
    * **SWE-bench Pro cap figures:** The SWE-bench Pro cap figures are one Claude Fable 5.1 run per cap at the default effort, run August 26, 2026, on a 100-problem subset stratified from reference 3’s 482-problem set, not comparable to its scores; at the default effort the runs at 16,384 and at 64,000 each solved 94 of the 100 problems.
    * **Turn length:** The per-turn distributions in the section’s dot plot come from the Claude Opus 5.5 and Claude Fable 5.1 runs at 128,000: no Opus 5.5 turn reached the cap (the longest was about 61,000 tokens, and 0.56% of its turns exceeded 16,384), and one Fable 5.1 turn reached 128,000 (0.46% of its turns exceeded 16,384). With the cap at 128,000, 2 of Claude Fable 5.1’s 14,331 turns were longer than 64,000 tokens, and no Claude Opus 5.5 turn was. With the cap at 128,000, 303 of Claude Fable 5.2’s 17,750 turns (1.7%) were longer than 16,384 tokens and 7 were longer than 64,000, counting the turns of attempts that were canceled and run again.

13. **Chartography:** Surge AI, “Chartography,” 2026.

    * **What was measured:** The complete released 100-question set, measured August 6 and 9, 2026 (Claude Opus 5 alone) and September 20, 2026 (Claude Opus 5.5), with Anthropic’s implementation on Claude Managed Agents (standard cloud sandbox; advisor configurations use the Managed Agents advisor).
    * **How scored:** Claude Sonnet 4.6 grades instead of the reference judge and the benchmark runs with tools, so scores compare across configurations here but not to the published leaderboard. They are also not comparable to the Chartography results in the Claude Opus 5.5 system card, which use a different grader and run at `max` effort. Two runs per configuration (three for Claude Opus 5.5), pooled; run-to-run spreads were up to 10 points.
    * **How priced:** Costs are what a customer running the agent routinely is billed: each chart’s first request reads the agent’s shared system prompt and tools from the cache, as it does when another session of the same agent ran in the previous 5 minutes. A chart run on its own costs about $0.03 USD more with Claude Opus 5 or Claude Opus 5.5 and about $0.12 USD more with Claude Fable 5.1. The August figures are re-priced this way from the runs’ usage records. Costs exclude sandbox time, which added under 1% to the August runs.
    * **Claude Fable 5.1 alone, August runs:** The runs of Claude Fable 5.1 alone are from August 24, 2026, under the platform’s launch serving settings, two runs per setting; six attempts hit the 15-minute session cap and score 0, and two charts per run were answered by Claude Opus 5 after a safety refusal.
    * **Claude Opus 5 with a Claude Fable 5.1 advisor:** The Claude Opus 5 low-effort executor with a Claude Fable 5.1 advisor ran twice on August 30, 2026, under the same settings (63.0 and 67.0, mean 65.0, at $0.47 USD a chart; the advisor was consulted on 88% of tasks in each run, and 4 of its 219 replies came from Claude Opus 5 instead, each after a production safety filter stopped the advisor’s own reply). That pairing matched Claude Fable 5.1 alone at `medium` within run-to-run noise (65.0 compared with 67.5) at about 1.8 times the cost per task: a consult that fires on most tasks costs more than running the stronger model itself.
    * **Claude Opus 5.5 runs:** Claude Opus 5.5 ran at `low`, with server-side fallback off and a safety classifier judging every tool call: three runs alone (70, 68, and 68) and three with a Claude Fable 5.1 advisor configured (59, 63, and 63), in which it consulted the advisor on 1 of 300 tasks.
    * **Results at `low` effort:** On this chart-reading benchmark, Claude Opus 5.5 at `low` scored 68.7 for about $0.03 USD a chart, against 62.5 for $0.15 USD from Claude Fable 5.1 at `low` and 49 for $0.16 USD from Claude Opus 5 at `low`.
    * **Claude Fable 5.1 alone, October runs:** For comparison with the Claude Opus 5.5 pairing, Claude Fable 5.1 alone at `high`, its default, was run three times on October 7, 2026, with the same implementation and platform settings as the Claude Opus 5.5 runs: 82, 79, and 79, a mean of 80.0.
    * **Consult rate:** The consult-rate comparison for the earlier pairings comes from rerunning the same configurations on the Messages API with a container tool set, August 10 to 11, 2026.

14. **Support-desk prompt-audit evaluation:**

    * **What was measured:** An Anthropic-constructed set of 44 support tickets with deterministic grading, run in early August 2026 and reported on August 8, 2026, under six system prompts, each adding to the same clean prompt one pattern common in prompts written for Claude Opus 4.8 and Claude Sonnet 4.6.
    * **The chart:** Each chart point is one of three cases (older model, newer model on the same prompt, newer model after the audit) averaged over the six prompts and 44 tickets.
    * **Results, Claude Opus 5:** On Claude Opus 5, the prompts written for Claude Opus 4.8 cost 36% more per ticket than they did on Claude Opus 4.8, for no change in accuracy. After the audit they cost 14% less on Claude Opus 5 than before it (from the unrounded means; the chart’s rounded costs, 3.43 and 2.93 US cents per ticket, give 14.6%), and Claude Opus 5 resolved 97% of tickets correctly, up from 92%. By pattern, on Claude Opus 5: removing “verify twice” cut the cost per ticket by a third, and removing “be maximally thorough” cut it almost as much; removing the retired thinking setting, the contradictory rules, and the hand-rolled scratchpad each restored 7 to 11 points of accuracy.
    * **Results, Claude Sonnet 5:** On the Claude Sonnet 4.6 to Claude Sonnet 5 migration, the audit took 14% off the cost per ticket at the same accuracy.
    * **Caveats:** The Opus 5 accuracy gain has a 95% confidence interval of 3 to 8 points; the Sonnet accuracy differences are within noise.

15. **Data-file question set:** An Anthropic-constructed set of 25 aggregate questions over a 1,862-row slice of a public liquor-sales CSV, with ground truth computed by pandas and exact-match grading, run on Claude Sonnet 5 and Claude Opus 5 with thinking disabled (the in-context arm cannot complete at the default), a 4,000-token output cap, and no prompt caching, three runs per configuration, run August 19, 2026. The file arm uploads the CSV through the Files API and uses the `code_execution_20260120` tool. The in-context arm’s three Claude Sonnet 5 runs answered 6, 7, and 7 of the 25 questions correctly; the chart’s label and the text give their mean, 6.67, to the nearest question, and the chart’s point is drawn at the mean, 26.7%.

16. **Cache duration measurement:**

    * **What was measured:** The 20-issue triage job from [Trim input and context tokens](https://platform.claude.com/docs/en/about-claude/models/optimizing-for-cost-and-intelligence#trim-input-and-context-tokens), run on Claude Sonnet 5 on August 23, 2026, and on Claude Opus 5.5 on September 19 and 20, 2026, at its default effort (`medium`) and at `high`, on the Messages API with the same harness (for Claude Opus 5.5, a port of it that sends the same request bodies), the Claude Opus 5.5 cells with `max_tokens` raised to 4,096, with pauses inserted before a randomly chosen share of turns (none, 5%, 10%, and every turn at 6 minutes on all 20 issues on both models, plus every turn at 2 minutes on Claude Sonnet 5; 20-minute and 45-minute pauses on a 5-issue subset on both models). The Claude Opus 5.5 figures on this page cover both effort levels.
    * **Other models and dates:** Claude Opus 5’s keep-alive figures below come from the same job on August 23, 2026, with `max_tokens` raised to 4,096, on the same schedules except the 2-minute and 45-minute pauses. Claude Sonnet 5.5 ran the same measurement as Claude Sonnet 5 (the same pause schedules and three cache settings, three runs per cell), with the ported harness used for Claude Opus 5.5, at its default effort, `high`, on September 24, 2026.
    * **How scored and priced:** Three runs per cell, cost computed from each response’s `usage` fields at list prices (for Claude Opus 5.5, $4 USD input, $5 USD 5-minute write, $8 USD 1-hour write, $0.20 USD cache read, and $20 USD output per million tokens; Claude Sonnet 5 ran on an Anthropic-internal organization whose usage is metered the same way as a customer organization’s), accuracy against the same gold labels.
    * **How run and priced, Claude Sonnet 5.5:** Claude Sonnet 5.5 set `max_tokens` to 4,096 on session requests and to 1 on keep-alive requests, ran on an Anthropic-internal organization whose usage is metered the same way as a customer organization’s, and is priced at its current list prices ($2 USD input, $2.50 USD 5-minute write, $4 USD 1-hour write, $0.10 USD cache read, and $10 USD output per million tokens). Apart from the higher `max_tokens`, which no turn reached, one input differs from the Claude Sonnet 5 runs: the job’s one animated GIF was sent as a PNG of its first frame, the only frame the API uses ([Vision](https://platform.claude.com/docs/en/build-with-claude/vision)), and the two count as the same number of input tokens.
    * **Break-even:** The break-even is about 3.3% of turns on Claude Sonnet 5 and 3.1% to 3.2% on Claude Opus 5.5: the median of each session’s break-even share, computed by the cost model from that session’s turn-by-turn context sizes, over all 45 Claude Sonnet 5 twenty-issue sessions and the 36 Claude Opus 5.5 twenty-issue sessions at each effort level (every pause schedule run on the full job, under all three cache settings, three runs each; the 5-issue cells are not in it). The break-even on Claude Sonnet 5.5 is about 3.1% of turns, the median over its 45 twenty-issue sessions. The cache duration chart plots these Claude Sonnet 5.5 sessions, three per point.
    * **5-minute and 1-hour settings, Claude Sonnet 5 and Claude Opus 5.5:** In the 5% cell the 5-minute and 1-hour settings tied on Claude Sonnet 5, because that draw’s pauses fell on small prefixes; on Claude Opus 5.5 they nearly tied. On Claude Sonnet 5, at its cache-read price of $0.20 USD per million tokens, a session cost $0.60 USD, $0.69 USD, and $0.99 USD on the 5-minute setting with no pauses, 5%, and 10% of turns paused, and $0.70 USD, $0.70 USD, and $0.71 USD on the 1-hour setting.
    * **Keep-alive requests, Claude Sonnet 5 and Claude Opus 5:** Anthropic measured keep-alive requests that refresh the 5-minute cache on Claude Sonnet 5 and Claude Opus 5 on August 23, 2026, and on Claude Opus 5.5 in the runs above, always sent with `max_tokens: 1`. On Claude Sonnet 5 they cost 7.7% less than the 1-hour setting with 5% of turns paused and about the same with 10%; on Claude Opus 5 no difference was measurable at either share; on both they cost more with a pause of 6 minutes or more before every turn. So on those two models the setting to use is the 1-hour duration, not keep-alive requests.
    * **Keep-alive requests, Claude Opus 5.5:** On Claude Opus 5.5 keep-alive requests cost 8% to 18% less than the 1-hour setting with 5% and 10% of turns paused (8% to 13% less at its default effort, `medium`, and 10% to 18% less at `high`; about 10% to 15% once between-session noise is removed by re-billing each keep-alive session’s own tokens at 1-hour cache prices), and more with a pause before every turn: 4% to 6% more at 6 minutes, 9% to 10% at 20 minutes, and 56% to 58% at 45 minutes.
    * **Requests with `max_tokens: 0`:** Measured October 20, 2026, on Claude Fable 5.1, Claude Opus 5.5, Claude Sonnet 5.5, and Claude Haiku 5.5, three times per model, on a 10,000-token system prompt with the 5-minute cache. A `max_tokens: 0` request sent 4 minutes after the cache write returned no output, read the whole entry, and wrote nothing. A request 4 minutes later, 8 minutes after the write, still read the whole entry. Without the `max_tokens: 0` request, the request at 8 minutes read nothing and wrote the prefix again, all 12 times.
    * **5-minute and 1-hour settings, Claude Sonnet 5.5:** With 5% of turns paused the 5-minute setting cost 5% more than the 1-hour setting on average (2% less to 12% more across the three runs), which is within run-to-run variation: that draw’s pauses fell on small prefixes, as on Claude Sonnet 5, and re-billing each 5-minute session’s own tokens at 1-hour cache prices gives about 1% more. With 10% paused it cost 54% more (36% to 73% more). With no pauses, the 5-minute setting cost 19% less than the 1-hour setting on average (3% to 32% less across the three runs; the 1-hour setting’s higher write price predicts about 20%), and 21% to 24% less in every run with 2-minute pauses.
    * **Keep-alive requests, Claude Sonnet 5.5:** Keep-alive requests cost 16% less than the 1-hour setting on average with 5% of turns paused (13% to 20% less across the three runs) and 8% less with 10% (3% to 10% less), and cost more with a pause of 6 minutes or more before every turn. With 5% and 10% of turns paused, the pauses lasted 6 to 32 minutes on Claude Sonnet 5.5 and on Claude Opus 5.5. Re-billing each keep-alive session’s own tokens at 1-hour cache prices, as for Claude Opus 5.5 above, gives 15% to 16% less at 5% paused and about 10% less at 10%, and with a pause before every turn 7% more at 6 minutes, 9% to 10% more at 20 minutes, and 66% to 73% more at 45 minutes. The 6-minute figures leave out run 3, in which 2 of that session’s 39 keep-alive requests timed out: the cache expired before those two turns, the session wrote 214,000 tokens to the cache against 80,000 to 85,000 in runs 1 and 2, and it cost 38% more than run 3’s 1-hour session.
    * **Keep-alive requests, Claude Sonnet 5.5, by run:** Comparing each run’s keep-alive session with the same run’s 1-hour session instead, keep-alive cost from about the same to 10% more at 6 minutes (runs 1 and 2; 4% more on their average), from about the same to 16% more at 20 minutes, and 64% to 80% more at 45 minutes.
    * **Keep-alive requests, Claude Sonnet 5.5, sample size:** The keep-alive chart’s 6-minute points average runs 1 and 2 for all three settings. Each cell is three sessions (two for the 6-minute figures above). With no pauses, keep-alive sends no extra requests and so matches the 5-minute setting, yet the two differed by as much as 23% within a single run, so a difference of a few percent in a three-run average is not a clear effect.
    * **Caching off and on, Claude Sonnet 5:** On Claude Sonnet 5, the same job was run with caching off and with caching on, three runs each on August 19, 2026, with `max_tokens` at 700: $3.36 USD against $0.57 USD a session on average, a saving of 83%.
    * **Priced from recorded token counts, Claude Sonnet 5.5:** Anthropic also re-priced the recorded token counts of the three Claude Sonnet 5.5 sessions with the 5-minute cache and no pauses for the caching figure in [Why caching comes first](https://platform.claude.com/docs/en/about-claude/models/optimizing-for-cost-and-intelligence#why-caching-comes-first). Each of these three sessions is one conversation of 40 requests over the job’s 20 issues. At list prices as of October 12, 2026, the sessions cost $0.51 USD each on average, from the usage fields, against $3.70 USD with every input token at the input price and output tokens unchanged: a saving of 86% (86% to 87% across the three sessions), or a factor of 7.3. At the launch cache-read price of $0.20 USD the saving is 82%, so the rise over the Claude Sonnet 5 figure comes from the lower cache-read price.
    * **Priced from recorded token counts, Claude Opus 5.5:** Re-priced the same way, the three Claude Opus 5.5 sessions at its default effort, `medium`, with the 5-minute cache and no pauses cost $1.02 USD each on average against $6.93 USD, a saving of 85%, or a factor of 6.8; the model used thinking in 79% of requests.
    * **How thinking was set, two sets of runs only:** The requests of the three Claude Sonnet 5.5 sessions with the 5-minute cache and no pauses set no thinking option, so thinking was left at the model’s default, and the model used it in 38% of requests. The requests of the Claude Sonnet 5 runs with caching off and with caching on also set no thinking option, so thinking was left at the model’s default, and the model used it in 41 of 121 requests with caching off and 40 of 120 with caching on.
    * **Latency after a pause:** On Claude Sonnet 5 and Claude Opus 5, the turn after a pause kept its warm-cache latency on the 1-hour setting.
    * **Changing the duration mid-conversation:** Measured October 21, 2026, on Claude Fable 5.1, Claude Opus 5.5, Claude Sonnet 5.5, and Claude Haiku 5.5, on the Messages API with no tools, adaptive thinking, `high` effort, a cache breakpoint on the system prompt, and [automatic caching](https://platform.claude.com/docs/en/build-with-claude/prompt-caching#automatic-caching) or an explicit breakpoint on the last block. The conversations held about 5,000 or 100,000 tokens of filler text, with fixed one-word assistant turns and no thinking blocks. In a conversation cached at 5 minutes, the first 1-hour request that added a turn read nothing and wrote the whole prompt at the 1-hour price (55 of 55). The next 1-hour request read everything (36 of 36). A system prompt cached at 1 hour from the first request was still read (12 of 12). A 1-hour request that added nothing read the 5-minute entries (31 of 31) and did not extend them: 8 minutes later, the same request read nothing (12 of 12). In a conversation cached at 1 hour, a 5-minute request read everything and wrote only its new turn (12 of 12). The requests ran in one Anthropic-internal organization on the Claude API.
    * **Changing the duration mid-conversation, how priced:** From the `usage` fields at list prices, at just over 100,000 tokens, with `max_tokens` at 16, the first 1-hour request that added a turn cost $2.01 USD, $0.80 USD, $0.40 USD, and $0.10 USD on the four models in the order named. A turn that read the cache cost $0.026 USD, $0.020 USD, $0.010 USD, and $0.005 USD. Claude Haiku 5.5 is at its [long context prices](https://platform.claude.com/docs/en/about-claude/pricing#long-context-pricing).

17. **Cache-read share in production:** Aggregated first-party Claude API usage for the 14 days ending August 23, 2026, direct API product only, Anthropic-internal organizations excluded, no organization identified. An organization-day counts as an agent loop when its requests carry tool definitions and tool results, its prompts hold 9 or more prior tool calls on average, caching was used, and it made at least 10 such requests (the API has no conversation identifier, so this stands in for conversation length): 303,003 organization-days across 106,487 organizations, median cache-read share 84.2% of all input tokens, upper quartile 91.7%. Use-case labels (the organization’s declared use case, or otherwise its classified one) cover 74% of those organization-days and 99% of their tokens; about 72% of coding organization-days read 80% or more. The top decile of organization-days reads 95.9% or more for coding and 94.2% to 94.8% for support, research, data, and other agents. The request-level split at 25 or more prior tool calls comes from a six-hour sample: coding 92% read, 7% write, under 1% uncached.

18. **Cache-break, compaction timing, and status-line measurements:**

    * **October 2026 test, one change to a long conversation:** Measured October 20, 2026, on Claude Fable 5.1, Claude Opus 5.5, Claude Sonnet 5.5, and Claude Haiku 5.5, on the Messages API with no tools, adaptive thinking, each model’s default effort, the 5-minute cache, a cache breakpoint on the system prompt, and [automatic caching](https://platform.claude.com/docs/en/build-with-claude/prompt-caching#automatic-caching). The conversation held about 101,000 tokens: a 20,000-token system prompt, 13 user turns of filler text, the model’s own reply to the first turn with its thinking block, and one-word replies to the rest. Once one request had cached the conversation, a second added one short turn, and each measured request sent that longer conversation with one change. Two conversations per model gave the same result.
    * **October 2026 test, tokens read and written:** With no change, and with a per-message effort change, the request read all 101,000 tokens and wrote none. With a 25-token mid-conversation system message, or a 25-token status line at the end of the newest user turn, it read them all and wrote only the new text. A top-level effort change (to `low` on Claude Fable 5.1 and Claude Sonnet 5.5, to `high` on Claude Opus 5.5 and Claude Haiku 5.5) read the 20,000-token system prompt and wrote 81,000 tokens. The same 25 tokens at the front or the end of the system prompt read nothing and wrote all 101,000. The request after a mid-conversation system message, a top-level effort change, or 25 tokens added to the end of the system prompt read the new prefix; a new status line at the front wrote everything again. A further test on October 21, 2026, on the same four models with conversations of 5,000 tokens, and on all but Claude Fable 5.1 with conversations of 100,000 tokens, all with one-word replies, sent a beta header for the first time mid-conversation, as a first per-message effort change may: that request read everything the request before it had cached, all 54 times. A system message sent with no beta header did the same, all 15 times.
    * **October 2026 test, how priced:** The chart gives the prompt side of one request, from its `usage` fields at list prices. The chart’s values, in the order system prompt edit, system message, top-level effort change, and per-message effort change: Claude Fable 5.1 $1.26 USD, $0.026 USD, $1.02 USD, and $0.025 USD; Claude Opus 5.5 $0.50 USD, $0.020 USD, $0.41 USD, and $0.020 USD; Claude Sonnet 5.5 $0.25 USD, $0.010 USD, $0.20 USD, and $0.010 USD. The unchanged request repeated an earlier request byte for byte; a new turn of about 25 tokens adds under $0.001 USD. On Claude Haiku 5.5, whose requests were over 100,000 prompt tokens and so at its [long context prices](https://platform.claude.com/docs/en/about-claude/pricing#long-context-pricing): $0.063 USD for the system prompt edit, $0.052 USD for the effort change, and $0.005 USD for the read. The requests ran on an Anthropic-internal organization whose usage is metered the same way as a customer organization’s. The requests left `prefix_mismatch_behavior` unset, and the API let their failing thinking blocks through, so it accepted the system prompt edits in these tests. Each request sent an earlier thinking block back. On the Claude API, the same edit can get a 400 error on all four models. See [Prefix checks on thinking blocks](https://platform.claude.com/docs/en/build-with-claude/preserved-thinking/prefix-checks).
    * **November 2026 test, edits after a compaction:** Run November 9, 2026, on Claude Opus 5.5 and Claude Fable 5.2, on the Messages API with adaptive thinking, `high` effort, no caching, one tool defined, `tool_choice` set to `none`, [`prefix_mismatch_behavior`](https://platform.claude.com/docs/en/build-with-claude/preserved-thinking/prefix-checks#mismatch-behavior) set to `"error"`, and [compaction at a token threshold](https://platform.claude.com/docs/en/build-with-claude/compaction-threshold) with a trigger of 50,000 tokens. A first request of about 55,700 tokens triggered a compaction, and its reply held a compaction block followed by a thinking block. The next request sent that reply back with one new user turn. Unchanged, it succeeded. With one tool added to `tools`, or with the system prompt reworded, it got the 400 error. In a conversation with no compaction, the same two edits got the 400 error, and so did removing a text block from an earlier user turn. One conversation of each kind per model. On Claude Fable 5.2, the first large conversation’s reply held no thinking block. A second conversation replaced the first, with a harder question, a higher `max_tokens`, and custom compaction `instructions`, and only the second counts. The requests ran on the Claude API.
    * **What was measured:** The triage agent’s long variant from [Trim input and context tokens](https://platform.claude.com/docs/en/about-claude/models/optimizing-for-cost-and-intelligence#trim-input-and-context-tokens), run August 24, 2026, on Claude Sonnet 5 with the 5-minute cache, cost from the usage fields at list prices, five sessions per arm: a no-change arm at the default effort throughout ($0.81 USD per session), and two arms that start at low effort and make the same two cache-breaking changes, a switch to the default effort and one added tool, either mid-session at requests 12 and 17 ($0.95 USD) or together on the first request after the first compaction ($0.75 USD).
    * **Fourth arm:** A fourth arm of six sessions, run August 25, 2026, made the same two changes on the request that triggered the first compaction ($0.92 USD per session): that request’s summarization pass wrote the 81,000-token context to the cache instead of reading it, so that pass cost $0.21 USD against $0.04 USD for the same pass in the boundary arm.
    * **Compaction:** Sessions first compacted at request 21 to 25 (16 of the 21 sessions at request 22), once the prompt passed the 80,000-token compaction trigger, and two no-change sessions compacted a second time near the end. The boundary arm’s lower total than the no-change arm reflects its low-effort requests before the change and those second compactions rather than caching: the two arms’ re-write costs differ by under $0.01 USD.
    * **Mid-session arm:** The mid-session arm paid $0.23 USD per session in cache re-writes; the difference between the mid-session and boundary arms was $0.20 USD with a 95% confidence interval of $0.11 USD to $0.29 USD. In the mid-session arm, the effort change and the added tool rewrote 39,000 and 60,000 cached tokens. One of its sessions ran cheap ($0.82 USD) after its model mis-called the search tool following compaction and got empty results; it is included, and without it the arm averages $0.98 USD.
    * **Accuracy and cache reads:** Accuracy averaged 14.2 of 20 labels in each August 24 arm and 14.7 in the August 25 arm; cache reads were 91% of prompt tokens with no changes, 85% mid-session, 91% at the boundary, and 86% with the changes on the triggering request.
    * **Separate measurement, status line:** A separate measurement on the 20-issue triage job from [Trim input and context tokens](https://platform.claude.com/docs/en/about-claude/models/optimizing-for-cost-and-intelligence#trim-input-and-context-tokens), run August 18, 2026, also on Claude Sonnet 5 with the 5-minute cache, priced the same way, three runs per arm: with a 25-token status line at the front of the system prompt, a run cost $4.24 USD on average ($4.12 USD to $4.47 USD across the three runs) and read nothing from the cache; with the same line at the end of the newest user turn, after the last cache breakpoint, a run cost $0.59 USD ($0.55 USD to $0.61 USD). The first is more than the same job cost with caching off. A later re-run with the same configuration gave $4.28 USD and $0.61 USD.
    * **Compaction trigger on Claude Haiku 5.5:** Measured October 21, 2026, on the Messages API with [compaction at a token threshold](https://platform.claude.com/docs/en/build-with-claude/compaction-threshold), no tools, adaptive thinking, the default effort (`medium`), the 5-minute cache, a cache breakpoint on the system prompt, and [automatic caching](https://platform.claude.com/docs/en/build-with-claude/prompt-caching#automatic-caching). Each session was one conversation of 45 requests: a 5,000-token system prompt, 10,000 tokens of filler text with every user turn, and one-word assistant turns, except that a reply with a compaction block was sent back whole. Four settings ran three sessions each: triggers of 150,000 tokens (the default), 90,000, and 50,000 (the lowest allowed), and no compaction. Costs within a setting agreed to within 4%. With the default trigger, 15 of each session’s 45 replies and all 3 summaries had prompts over 100,000 tokens. With a trigger of 90,000, the largest prompt held 97,269 tokens. Compaction ran at the first request whose whole prompt had reached the trigger, counting the system prompt, cache reads, and cache writes. The summary was written from that prompt plus 44 tokens, which together were up to 7,269 tokens over the trigger. Three more sessions, with a 22,000-token system prompt and a trigger of 50,000, showed that the system prompt counts. The summaries were short (184 to 640 output tokens) because the text was filler. The requests ran in one Anthropic-internal organization on the Claude API.
    * **Compaction trigger on Claude Haiku 5.5, how priced:** From the `usage` fields at list prices, a session cost $0.272 USD with the default trigger, $0.082 USD at 90,000, $0.075 USD at 50,000, and $0.729 USD with no compaction. Per request, from the request after the first compaction through the last compaction, the three triggers cost $0.00605 USD, $0.00181 USD, and $0.00166 USD. With every prompt at the prices for prompts up to 100,000 tokens, the default would cost $0.00206 USD per request, and a trigger of 90,000 would save 12%. A compaction’s summary and reply are each priced by their own prompt’s size.

19. **Cache duration measurement on Claude Fable 5.1 and Claude Fable 5.2:** The same 20-issue triage job and harness as reference 16, with `max_tokens` raised to 4,096, run August 23 and August 26, 2026, on the Claude Fable 5.1 launch snapshot at its launch prices ($10 USD input, $12.50 USD 5-minute write, $20 USD 1-hour write, $0.25 USD cache read, $50 USD output per million tokens), three settings per schedule: the 5-minute cache, the 1-hour cache, and the 5-minute cache kept warm by a `max_tokens: 0` request on the unchanged prefix every 4 minutes, timed from the previous request’s start (the August 23 runs sent keep-alive requests with `max_tokens: 1`; in the August 26 cells reported here, every answered keep-alive request refreshed the cache and its response reported no output tokens). Schedules: no pauses, 10% of turns, and every turn at 6 minutes on all 20 issues, and 45-minute pauses on the 5-issue subset; three runs per cell (six for the August 26 keep-alive cell with 45-minute pauses), cost computed from each response’s `usage` fields at list prices, accuracy against the same gold labels (12 to 18 exact labels of 20). Per-session means on August 26 for the 5-minute, 1-hour, and keep-alive settings: no pauses $2.42 USD, $3.09 USD, $2.29 USD; 10% paused $4.50 USD, $2.96 USD, $2.36 USD; every turn $22.89 USD, $3.01 USD, $2.62 USD; the August 23 cells agree within 6%. The 45-minute figures ($1.68 USD, $0.59 USD, and $0.71 USD per 5-issue session) are from later sessions of August 26: that day’s first set of sessions was cut off when its machine was shut down, and the second was affected by a fault in the service and is set aside. The third set gives the 5-minute and 1-hour figures; its three keep-alive sessions sent each keep-alive request once, lost requests to rate-limit refusals, and are not in the mean. The keep-alive figure is the mean of six further sessions that sent any refused keep-alive request again within two seconds. The August 23 runs gave $1.67 USD, $0.58 USD, and $0.70 USD. The break-even between the 5-minute and 1-hour settings is 3.1% of turns, the same measure as reference 16. Claude Fable 5.1’s cache read costs 0.025x the input price while its cache writes keep the standard multipliers, so a keep-alive request that re-reads the prefix is cheap and the 1-hour duration’s write premium is the larger bill, except with 45-minute pauses, where the keep-alive requests cost more than the premium. Claude Fable 5.2 ran the same job at `high`, its default on the Messages API, and at list prices ($8 USD input, $10 USD 5-minute write, $16 USD 1-hour write, $0.20 USD cache read, $40 USD output per million tokens). Like the Claude Opus 5.5 cells in reference 16, it used a port of the harness that sends the same request bodies, with `max_tokens` raised to 4,096. Schedules: no pauses, 5% and 10% of turns, and every turn at 6 minutes on all 20 issues, and 20-minute and 45-minute pauses on the 5-issue subset, three runs per cell. The 45-minute cells were measured twice; their figures pool both sets of three sessions and, as with Claude Fable 5.1, leave out the keep-alive sessions that lost keep-alive requests (here, to timeouts; one in each set), so the 45-minute keep-alive figure is the mean of four sessions and the 5-minute and 1-hour figures the mean of six. Throughout, the keep-alive requests were sent with `max_tokens: 0`. The test client waits 30 seconds for a keep-alive request and does not retry. Across the schedules listed above, it stopped waiting for 3 of 886 keep-alive requests, all in the 45-minute cells, and each time the cache expired and the next keep-alive request wrote the prefix again. Per-session means for the 5-minute, 1-hour, and keep-alive settings: no pauses $2.18 USD, $2.66 USD, $2.23 USD; 10% paused $4.16 USD, $2.82 USD, $2.29 USD; every turn at 6 minutes $20.36 USD, $2.61 USD, $2.50 USD; and $1.43 USD, $0.53 USD, and $0.65 USD per 5-issue session with 45-minute pauses. The Claude Fable 5.2 savings in [Pick the cache duration](https://platform.claude.com/docs/en/about-claude/models/optimizing-for-cost-and-intelligence#pick-the-cache-duration) are taken before rounding. With the two sessions that lost keep-alive requests included, the 45-minute keep-alive mean was $0.73 USD, $0.20 USD more than the 1-hour setting.

20. **Terminal-Bench 3:** the public terminal-agent benchmark’s 74 tasks, run on [Claude Managed Agents](https://platform.claude.com/docs/en/managed-agents/overview) with two custom tools, a shell and a file editor that the evaluation harness runs in each task’s own container, in place of the platform’s built-in tools, and otherwise at the platform’s default settings for external accounts, two runs per model at `high` effort, August 27 to 28, 2026. These runs used Terminal-Bench version 3.0, and their scores are not comparable with the public Terminal-Bench leaderboard or with the Terminal-Bench 4.0 results in the Claude Opus 5.5 system card, which come from runs in Claude Code at `max` effort. Each task’s time limits are 2.5 times the benchmark’s own, which gives the agent between 75 minutes and 20 hours per task (5 hours for the median task), and each task gets three times the memory it specifies, from 6 GiB to 96 GiB, with extra memory for the 12 tasks that run helper services. The agent had no general internet access: its containers could reach an internal package mirror, a short list of download sites including GitHub and the Python Package Index, and a few sites specific to some tasks, and eight of the tasks had no network access at all. Scores are raw pass rates over the 148 attempts per model; single runs swing by 5 to 11 points. Costs are what a customer would be billed at list prices, re-priced request by request from the runs’ usage records with the 5-minute cache lifetime. Claude Opus 4.7, Claude Opus 4.8, and Claude Opus 5 each spend $8 USD to $15 USD per task. Claude Opus 4.7 ended 11 of its 148 attempts at its output cap.

21. **DRACO:** Perplexity, “DRACO: a Cross-Domain Benchmark for Deep Research Accuracy, Completeness, and Objectivity,” arXiv:2602.11685, 2026.

    * **What was measured:** Its 100 research tasks across 10 domains are graded against expert-written rubrics of about 40 weighted criteria each, and the score is the weighted share of criteria met, from 0 to 100.
    * **Configurations:** Every configuration ran on the Claude API with Claude Opus 5.5, the default adaptive thinking, the production safety classifiers on, and `max_tokens` at 128,000 with streaming: a single agent at `medium` effort (the model’s default) and at `low`, the single agent at `medium` with the sentence and the clock, and a team at `medium` with and without them. The team is a lead agent that can start helper agents of the same model through a tool, with no cap on their number.
    * **The sentence:** The two changes are a sentence and a clock. The sentence, “Time matters here: do not spend time that can be avoided, and the earlier a correct result is obtained, the better.”, goes at the end of the task in the agent’s first `user` message, after a blank line, and at the end of each helper’s brief.
    * **The clock:** The clock is the elapsed time in whole seconds, such as `[elapsed 252s]`, added before every request, including the first, to the end of the newest `user` message: in its own text block after the task on the first request, and at the end of the last tool result’s text, after a blank line, when the message carries tool results. Earlier clocks stay in place, so the cached prefix still matches on the next request. Every agent in a team reads the same clock, and the system prompt doesn’t change.
    * **In the measured runs:** The measured runs used this wording and format. Their clock started at the first token of the first response rather than at the start of the task. In the measured team runs, a helper’s report reached the lead in a separate message after the clock, not inside the last tool result.
    * **When:** Each configuration made three attempts at each task, with a four-hour limit per attempt, run September 24, 2026, and all configurations of a set started together.
    * **Tools:** The agents used search and fetch tools that the evaluation harness hosts over an Anthropic web index, and Python and a shell in a sandbox with no network access. Those tools set part of the time, and yours will run at a different speed, so the page gives time as a ratio between configurations, not in minutes.
    * **How timed:** Time is the wall-clock time of an attempt, from its first request to the end of the last request by any agent, including tool runs, averaged over a task’s attempts. A typical-task figure is the median, over tasks, of each task’s ratio between two configurations.
    * **How priced:** Each task’s cost is its requests priced at Claude Opus 5.5’s public list prices, with prompt caching billed as it would be for a customer who sets a cache breakpoint at the end of each request and uses the 5-minute cache lifetime. Each request reads the previous request’s prompt from the cache and writes the rest. An attempt’s first request, and any request that starts more than 5 minutes after the one before it, writes its whole prompt. Costs cover model tokens only; the harness’s tools add no charges.
    * **How scored:** All intervals are 95% bootstrap intervals over tasks, and score changes are paired differences over tasks. Claude Opus 5 grades the answers, so Claude Opus 5.5 doesn’t grade its own work, and each answer’s score averages five judging runs.
    * **Caveats:** A production safety classifier stopped three attempts in each configuration, all on one task, and those attempts score 0; leaving that task out changes no finding. The runs also passed each agent’s tool use through an Anthropic-internal safety check that customer requests don’t have, which adds time to each request in every configuration. On DRACO, the single agent without the changes made about twice as many requests, and the team about a third more, so the check probably makes the DRACO time savings look slightly larger.
    * **Results, single agent:** Results for [Show the model elapsed time](https://platform.claude.com/docs/en/about-claude/models/optimizing-for-cost-and-intelligence#show-the-model-elapsed-time): with the changes, the single agent took 47% less time at a 60% lower cost on the typical task, its average cost fell from $1.13 USD to $0.44 USD per task, and its score was 4.1 points lower (95% interval 2.9 to 5.2 lower).
    * **Results, lower effort:** Lowering the single agent’s effort saved more time and cost than the changes did, and lost more score. At `low` effort, it scored 13.3 points lower on DRACO, 3.4 on HLE, and 14.0 on the physics set than at `medium`, and the typical task took 84%, 30%, and 47% less time. With the changes at `medium` effort, it scored 9.2, 2.5, and 11.0 points higher than at `low`, and the typical task took longer than at `low` by a factor of 1.2 to 3.2.
    * **Results, team, helpers:** The team’s lead rarely started helpers. Without the changes, it started a helper in only 5 of 300 attempts on DRACO, 13 of 1,479 on HLE, and none of 280 on the physics set.
    * **Results, team:** So the team results mostly show the lead agent working alone, with the team’s own instructions and tools. Without the changes, the team already took about half the single agent’s time on the typical DRACO task, and scored 3.3 points lower (95% interval 2.1 to 4.6 lower). With the changes, the team took 17% less time at a 20% lower cost on the typical DRACO task, and scored 1.6 points lower (95% interval 0.3 to 2.8 lower).

22. **HLE:** Phan et al., “Humanity’s Last Exam,” arXiv:2501.14249, 2025. Expert-written questions with exact answers, graded against the reference answers. Measured on the first 500 questions of the September 10, 2025, release, images included, with the benchmark’s own sources blocked from search, and the same setup as reference 21. Each configuration made three attempts at each question, run September 24, 2026. Claude Opus 5 compares each answer with the reference answer, using the benchmark’s published judge prompt, and the majority of three judgings counts. The scores cover 493 questions in every configuration. For five of the others, the grading request was over the judge’s 1M-token limit, and the other two are left out because the run of the single agent without the changes stopped before three of its attempts on them finished. Time and cost ratios cover 492 questions for the single agent and 491 for the team, because one or two questions have no timing. A production safety classifier stopped 3% to 4% of each configuration’s attempts, and those attempts score 0; leaving them out changes no finding. Results for [Show the model elapsed time](https://platform.claude.com/docs/en/about-claude/models/optimizing-for-cost-and-intelligence#show-the-model-elapsed-time): with the changes, the single agent took 14% less time at a 9% lower cost on the typical question. With the Claude Opus 5 judge, its score showed no clear change (0.9 points lower, 95% interval 2.5 lower to 0.7 higher). With a second grader, Claude Opus 4.6, its score was 1.9 points lower (95% interval 0.2 to 3.7 lower). Average time fell further than the typical question’s: average time fell 43% and average cost 37%, because the changes cut a few very long questions short. The team’s time on the typical question changed by 3% or less, and its score didn’t change clearly.

23. **Physics set:** An internal set of 70 research-level physics problems, adapted from the public CritPt benchmark: Zhu et al., “Probing the Critical Point (CritPt) of AI Reasoning: a Frontier Physics Research Benchmark,” arXiv:2509.26574, 2025. Expert reviewers corrected the problem statements. Claude Opus 4.6 grades each answer with partial credit, using the set’s grading prompt, against expert reference solutions that aren’t public, so the scores can’t be compared with published results. The score is the mean grade over a problem’s attempts, averaged over problems, in points out of 100. Measured on all 70 problems, four attempts per problem, run September 24, 2026. Every agent had a Python tool, a shell, and a file editor in a sandbox container with no network access, and no search or fetch tools. No safety classifier stopped an attempt on the physics set. Otherwise the setup is that of reference 21. Results for [Show the model elapsed time](https://platform.claude.com/docs/en/about-claude/models/optimizing-for-cost-and-intelligence#show-the-model-elapsed-time): with the changes, the single agent took 7% less time at a 4% lower cost on the typical problem, and its score was 3.0 points lower (95% interval 0.4 to 5.6 lower). The team’s time on the typical problem changed by 3% or less, and its score didn’t change clearly. The single agent’s average time fell 14%. The single agent’s whole average time saving comes from one problem, on which the agent without the changes ran code for about half an hour per attempt; without that problem, its average time is about the same with and without the changes.

24. **tau2-bench retail:** Barres et al., "τ²-Bench: Evaluating Conversational Agents in a Dual-Control Environment," arXiv:2506.07982, 2025.

    * **What was measured:** The retail domain’s 114 tasks ran on the public harness against the Claude API, with Claude Haiku 4.5 as the simulated user, Claude Sonnet 5 as the natural-language judge, and prompt caching on; the tasks were split into 57 search and 57 held-out.
    * **When:** The two searches ran on September 6, 2026, driven by the Claude API skill’s `hillclimb` command. The caching before-and-after pair ran on September 8, 2026.
    * **How scored:** In the searches, the starting points and the confirmed configuration are the mean of three held-out runs, kept steps were judged on two runs, and other candidates were scored on one or two runs. The caching pair: three runs each on all 114 tasks with only the harness’s cache breakpoints toggled, the configuration the `cost-optimize` command produced in an earlier run. Held-out numbers are on 57 tasks the search never read.
    * **How priced:** Cost per task prices the agent’s and the simulated user’s token counts at list prices (Claude Opus 5 $5 USD and $25 USD, Claude Sonnet 5 $2 USD and $10 USD per million input and output tokens, cache reads and writes at their published rates) and excludes the judge; percent changes come from unrounded costs; the monthly figure is the agent’s tokens alone, $0.135 USD and $0.047 USD per task, times 10,000. At 10,000 conversations a month, that is about $1,350 USD before the first search and $470 USD after.
    * **Caveats:** These measurements ran on earlier Claude Opus and Claude Sonnet models. The caching pair ran on Claude Sonnet 5, and the second search started from that model. The first search went from Claude Opus 5 to Claude Sonnet 5.
    * **Caching pair:** The pair ran on Claude Sonnet 5 at the default effort. The public harness, as shipped, sends the whole conversation uncached on every turn. The cached configuration has one breakpoint on the system prompt and one on the latest message. Both searches ran with that caching on. Cost per task went from $0.223 USD uncached to $0.062 USD cached, a 72% saving, and the pass rate from 79.2% to 76.0%. Identical cached runs of that configuration ranged from 85 to 93 of 114 across days. Every cached run scored at or below every uncached run, but the gap of under 4 tasks sits inside the spread of identical cached runs, so the accuracy change is too small to measure at this sample size.
    * **How the search ran.** The `hillclimb` command asks four questions, presents a plan, and waits for approval before it spends anything. In the first search, the plan left the user simulator, grader, caching, temperature, and tasks unchanged. The last of the four questions began: `One pass over the full set is 114 cases x 1 rep on claude-opus-5, roughly 22 minutes.` Each round, the search proposes one change and runs the full set. It keeps the change only when the number moved and the predicted mechanism shows in the usage data. It stops when three rounds in a row bring nothing, then confirms the winner on fresh runs.
    * **First search, result.** The search cut cost per task by 61% while holding the pass rate within a 2-point band set before the search: from Claude Opus 5 at the default effort ($0.142 USD a task, 76.0% passed) to Claude Sonnet 5 at `low` with one cost-neutral prompt edit ($0.055 USD, 74.3%). The search cost $179 USD in evaluation runs and $228 USD in its own tokens.
    * **First search, start: Claude Opus 5, default effort.** 76.0% at $0.142 USD. Three identical runs spanned 43 to 44 of 57. The search set the floor 2 points under, at 74.0%, and rounded it up to 43 of 57 (75.4%) for its verdicts.
    * **First search, step 1, effort to `low`: kept.** 77.2% on the two runs that kept it, 77.8% on a three-run confirm after the search, at $0.119 USD, 17% cheaper. The search’s own status line reads, in part: `two runs held-out 42 and 46, mean 44.0 >= floor 43; cost mean $0.1187 <= gate $0.1208; mechanism confirmed (output tokens -34% with calls flat)`.
    * **First search, step 2, Claude Sonnet 5 at `low`: kept.** 75.4% at $0.055 USD, 61% cheaper.
    * **First search, step 3, a prompt edit (look the customer’s orders up after login instead of asking for an order ID): kept on selection, then did not hold.** 79.8% on two runs; 74.3% on three fresh runs. The search left it in as cost-neutral: the freed turn became another lookup turn.
    * **First search, step 4, a prompt edit (transfer to a human only when asked): rejected and reverted.** 71.9%. It fixed the 3 cases it targeted and broke 10 others with a generic “say what you can and can’t do” template.
    * **First search, step 5, a prompt edit: not run.** Its predicted gain of 0.5 tasks was under the search’s 2-task adoption gate.
    * **First search, confirm: Claude Sonnet 5 at `low` with the step-3 prompt, three fresh runs.** 74.3% at $0.055 USD, inside the 2-point band by 0.14 of a task, 1 task in 57 under the start, and below the 43-of-57 floor the search registered. This configuration’s five runs spanned 42 to 46, wider than the start’s 43 to 44.
    * **First search, what it showed.** The effort and model levers produced the savings, and each one’s mechanism confirmed it. The prompt lever produced real behavior changes but no durable gain. On this workload, the number of turns and the cached prefix each turn re-reads set the cost per task, not the wording.
    * **Second search.** It started from Claude Sonnet 5 at the default effort with caching on: 79.5% at $0.062 USD on the held-out half, with three runs spanning 42 to 47 of 57, so the floor was 45 of 57 (78.9%). Identical runs of a starting configuration differed by up to 5 tasks in 57 here. The second search kept nothing. Effort at `low`, two prompt edits, and both together each scored 77.2%, under the floor, and saved 10% to 14%, short of the search’s 15% cost gate. A prompt edit for accuracy scored 79.8% on two runs and 73.7% on three fresh runs, and was reverted. The search took about 19 evaluation runs and $120 USD.

25. **Claude Managed Agents task set:**

    * **What was measured:** An Anthropic-internal set of 79 scripted agent tasks in eight areas, including memory, multiagent, and long-context work, run as [Claude Managed Agents](https://platform.claude.com/docs/en/managed-agents/overview) sessions in which the test answers every tool call. Each task ran five times per model.
    * **Runs:** The figures are from one run per model on October 7, 2026, graded that day. In three more runs of the same tasks on October 8 and 9, 2026, Claude Haiku 5.5 passed 91% to 93% of attempts, and in one more run on October 8, Claude Haiku 4.5 passed 63%.
    * **How scored:** An attempt passed only if the grader, Claude Sonnet 4.6, grading once, marked every line of the task’s checklist as met, so pass rates depend on the grader. On all but one task, a separate call, shown the tool results in full, graded the line that checks the files and messages the agent wrote through its tools against those results.
    * **How priced:** Costs are token costs at list prices with 5-minute prompt caching, priced request by request, and exclude session runtime.
    * **Results, token prices and cost:** Claude Haiku 4.5 did not cache 80% of its requests: each had a prompt of about 4,100 tokens or fewer, and its minimum cacheable prompt length is 4,096 tokens (512 for Claude Haiku 5.5). From Claude Haiku 4.5 to Claude Haiku 5.5, token prices fell by up to 90%, and the token cost of the 79 tasks fell by about 75%. The token cost fell less than the prices because about 5% of Claude Haiku 5.5’s requests had prompts over 100,000 tokens, which pay higher prices ([Long context pricing](https://platform.claude.com/docs/en/about-claude/pricing#long-context-pricing)), and they carried 73% of its cost.
    * **Thinking:** Anthropic set Claude Haiku 5.5’s effort to `medium` and sent no thinking setting or output limit for either model, so thinking was left to Claude Managed Agents’ own settings for each model. Claude Haiku 5.5 used thinking in 59% of requests, and Claude Haiku 4.5 in 22%. The comparison is of each model as served, not at equal settings.
    * **Cost without caching, priced from recorded token counts:** Anthropic also re-priced the recorded token counts of Claude Haiku 5.5’s October 7 run for the caching factor in [Why caching comes first](https://platform.claude.com/docs/en/about-claude/models/optimizing-for-cost-and-intelligence#why-caching-comes-first). Claude Managed Agents applies prompt caching itself, so the factor compares two prices for the same requests, not two settings.
    * **The factor:** The factor, 1.7, is the run’s token cost with every input token at the input price, output tokens unchanged, divided by its token cost with each session priced by itself: each request’s prior prompt as a cache read and its new tokens as a 5-minute cache write. Each request is priced for its own prompt length in both costs, so the 87 requests over 100,000 tokens pay the higher prices in both. On the token counts as recorded, which this guide’s costs for the run use, the factor is 1.9, because the five attempts of a task ran side by side and read each other’s cache entries.
    * **Why the factor is low:** The factor is low because the sessions are short, a median of 4 requests: most input tokens arrive as tool results on the second or third request and are read from the cache only once or twice. Eight long-context tasks hold three quarters of the cost. A second run, on October 8, also gives 1.7.

26. **Answer-format measurement:**

    * **What was measured:** The 20-issue triage job from [Trim input and context tokens](https://platform.claude.com/docs/en/about-claude/models/optimizing-for-cost-and-intelligence#trim-input-and-context-tokens), run on Claude Sonnet 5 with prompt caching on and no thinking setting in the request, so thinking was left at the model’s default, under three final-answer instructions, three runs per instruction.
    * **Two-line instruction:** The original asked for two lines: `4. Finish with exactly two lines: LABEL: <one of: bug-confirmed, needs-more-info, duplicate-candidate, feature-request, upstream-issue, perf, ui-polish> SUMMARY: <one or two sentences for the engineering team>`
    * **One-line instruction:** The shorter variant asked for one: `4. Finish with exactly one line in this form: DECISION | LABEL | REASON where DECISION is one of: triage-now, needs-info, close-duplicate; LABEL is one of: bug-confirmed, needs-more-info, duplicate-candidate, feature-request, upstream-issue, perf, ui-polish; REASON is one clause under 15 words. Output nothing after that line.`
    * **Memo instruction:** The longer variant asked for a memo with six headed sections: problem summary, evidence, duplicate check, recommended label, next steps, and confidence.
    * **Also in the instructions as sent:** As sent, the two-line instruction also said “Be concise.” and the memo instruction “Be thorough and explicit.”
    * **When:** The two-line and one-line instructions ran on August 18, 2026, with `max_tokens` at 700, and the memo instruction on August 19, 2026, with `max_tokens` at 3,000. No response reached its cap.
    * **How scored and priced:** Figures are the mean of the three runs at Claude Sonnet 5’s list prices, and accuracy is exact match against the gold labels.
    * **Results:** The one-line answer used 39% fewer output tokens than the two-line original and cost 13% less per run (from the unrounded means; the chart’s rounded costs, $0.49 USD and $0.57 USD, give 14%). The memo used six times the output tokens of the two-line original and cost 2.8 times the one-line answer.
    * **Thinking:** About half of the responses included thinking, and its tokens are counted in the output tokens.

27. **Tool search measurement:**

    * **What was measured:** The 20-issue triage job from [Trim input and context tokens](https://platform.claude.com/docs/en/about-claude/models/optimizing-for-cost-and-intelligence#trim-input-and-context-tokens), run on Claude Sonnet 5 on August 19, 2026, with prompt caching on and no thinking setting in the request, so thinking was left at the model’s default, three runs per configuration. The agent had its own two tools plus real tool definitions from public MCP servers, for a total of 7, 17, 52, 102, 252, or 502 tools, with every definition loaded or with the added ones marked `defer_loading` behind tool search.
    * **How scored and priced:** Figures are the mean of the three runs at Claude Sonnet 5’s list prices, and accuracy is exact match against the gold labels.
    * **Results:** With every definition loaded, the run cost rose from $0.55 USD at 7 tools to $1.02 USD at 502 tools, nearly double. With tool search it was $0.55 USD to $0.56 USD at every catalog size, 45% less at 502 tools (from the chart’s rounded costs, $0.56 USD and $1.02 USD; the unrounded means give 45.6%). Every run answered 15 to 18 of the 20 issues correctly, with or without tool search.
    * **Caveats:** No run called a tool from the catalog or the tool search tool: the agent’s own two tools were always loaded, and every tool call went to one of them. The measurement shows what carrying unused definitions costs.
    * **Separate measurement:** In a separate measurement on the same model and date, with a public GitHub MCP server attached through the MCP connector and no catalog, three runs with the server’s toolset deferred cost 20% less than three runs without ($0.56 USD and $0.70 USD per run), and the three runs of each arm answered 17, 16, and 16 issues correctly. The requests in this separate measurement included no tool search tool. With the toolset loaded, each run called one of the server’s tools, `issue_read`, 3 or 4 times; with it deferred, no run called any of the server’s tools.

28. **Input trimming and context lifecycle measurements:**

    * **What was measured:** The 20-issue triage job from [Trim input and context tokens](https://platform.claude.com/docs/en/about-claude/models/optimizing-for-cost-and-intelligence#trim-input-and-context-tokens) and its long variant, run on Claude Sonnet 5 on August 19, 2026 (dated in UTC), three runs per setting, with no thinking setting in the request, so thinking was left at the model’s default; about 3 in 10 responses included thinking.
    * **The chart:** The chart in [Manage the context lifecycle](https://platform.claude.com/docs/en/about-claude/models/optimizing-for-cost-and-intelligence#manage-the-context-lifecycle) compares four settings on each job: the job with prompt caching and input trimming (image resizing and tool search) on, and the same with one lever added, which is context editing, compaction, or the prune. The chart counts a change of under 10% as no change.
    * **Lever settings:** The lever settings differed between the two jobs: context editing cleared at least 2,000 tokens once the prompt passed 20,000 on the 20-issue job, and at least 40,000 once it passed 50,000 on the long one, keeping the three most recent tool uses, and compaction triggered at 50,000 input tokens on the 20-issue job and 80,000 on the long one.
    * **How priced:** Each cost is the mean of the three runs, from the responses’ usage fields at Claude Sonnet 5’s list prices, with cache writes at $2.50 USD and cache reads at $0.20 USD per million tokens.
    * **Results, input trimming:** A fifth setting, prompt caching with no input trimming, cost $0.57 USD a run on the 20-issue job and $1.38 USD on the long one, so input trimming took 26% off the first and 21% off the second. Against the same 20-issue job with caching off, which cost $3.36 USD a run (reference 16), prompt caching and input trimming together saved 88% (the unrounded means give 87.5%).
    * **Results, 20-issue run:** On the 20-issue run, where the job with no lever cost $0.42 USD a run, context editing cost 73% more, compaction ran once near the end of each run and cost 7% less, and the prune rewrote nothing, because no search result was over its 2,000-character threshold.
    * **Results, long run:** On the long run, where the job with no lever cost $1.09 USD a run, the prune cost 39% less, compaction 32% less, and context editing 4% more.
    * **Cache reads, long runs:** In the long runs with the prune, 89% of prompt tokens were read from the cache on the first request after a task boundary and 81% on the other requests. Over the whole of the long runs, 85% of prompt tokens were read from the cache with the prune and 85% with context editing, against 95% with no lever.

29. **Internal coding benchmark (subagent measurement):**

    * **What was measured:** 134 repository coding tasks, each graded pass or fail by tests the agent cannot see, five attempts per task in each of three runs, October 21 to 23, 2026, on [Claude Managed Agents](https://platform.claude.com/docs/en/managed-agents/overview) with its own [multiagent orchestration](https://platform.claude.com/docs/en/managed-agents/multiagent-orchestration) (the `multiagent_20261001` type): one predefined agent as the subagent, with inline agents and dynamic workflows turned off.
    * **Configurations:** Claude Opus 5.5 alone at `medium`, its default, and at `low`; and Claude Opus 5.5 at `medium` with Claude Haiku 5.5 subagents at `medium`, once with no added prompt and once with a 113-word delegation prompt as the orchestrator’s system prompt. A fifth configuration, with a longer prompt, is not reported. The evaluation set no thinking option, so thinking ran at its default: on, with the model choosing when to think.
    * **Tools:** Every agent used two custom tools in place of the platform’s built-in tools: a shell and a file editor. The evaluation runs both in each attempt’s own sandbox. As part of the evaluation’s safety setup, their calls went through an extra check.
    * **Results:** Attempts passed and cost per attempt were 72.1% and $4.78 USD for Claude Opus 5.5 alone at `medium`; 68.8% and $3.35 USD with subagents and no added prompt; 67.9% and $3.27 USD with subagents and the prompt; and 63.0% and $1.84 USD alone at `low`.
    * **Compared with Claude Opus 5.5 alone at `medium`:** With the prompt, 32% less cost (95% interval 29% to 35%) and 4.2 percentage points fewer passed (1.3 to 7.1). With no added prompt, 30% less (27% to 33%) and 3.3 fewer (0.8 to 5.8). Alone at `low`, 62% less (59% to 64%) and 9.1 fewer (5.0 to 13.3), a comparison added after the runs. Differences are paired by task within each run, and the intervals are bootstrap intervals over the 134 tasks.
    * **Compared with lower effort:** Sending a share of tasks to `low` and the rest to `medium` gives a straight line between those two results, a calculation and not a run. At their own cost, the configurations with subagents passed 0.5 percentage points more than that line with the prompt (2.3 fewer to 3.2 more) and 1.1 more with no added prompt (1.2 fewer to 3.3 more): neither above nor below it. The cost per passed attempt was $6.63 USD alone at `medium`, $4.86 USD with subagents and no added prompt, $4.81 USD with the prompt, and $2.92 USD at `low`.
    * **How priced:** Costs are token costs at list prices with 5-minute prompt caching, each request priced on its own prompt length ([Long context pricing](https://platform.claude.com/docs/en/about-claude/pricing#long-context-pricing)), and exclude session runtime. The costs leave out the evaluation’s extra check on tool calls; with it counted, the saving with the prompt is 27% (25% to 30%).
    * **What counts as a failure:** An attempt counts as a failure if a safety check stopped it, if the platform’s safeguard refused a turn, or if the evaluation voided it because it could not confirm that its safety checks saw every step. Voided attempts fell only on the configurations with subagents: 72 of 2,010 with the prompt, 57 of them in one run. With that configuration’s part of the run made again, it passed 3.6 percentage points fewer than Claude Opus 5.5 alone (1.0 to 6.3). With every attempt that a safety check stopped or the evaluation voided left out on both sides instead, it passed 1.7 fewer (4.4 fewer to 1.1 more). So part of the loss, but not all of it, comes from the evaluation’s own rules. One attempt of Claude Opus 5.5 alone at `medium`, cut at the three-hour limit, has no result and is left out; with subagents, the same cut counts as a failure.

## Next steps

<CardGroup cols={2}>
  <Card title="Prompt caching" icon="database" href="https://platform.claude.com/docs/en/build-with-claude/prompt-caching">
    The largest free win on this page: setup, lifetimes, and diagnostics.
  </Card>

  <Card title="Effort" icon="gauge" href="https://platform.claude.com/docs/en/build-with-claude/effort">
    Trade intelligence for latency and cost within a single model.
  </Card>

  <Card title="Choosing the right model" icon="settings" href="https://platform.claude.com/docs/en/about-claude/models/choosing-a-model">
    Evaluate capability, speed, and cost across the Claude model family.
  </Card>

  <Card title="Session budgets" icon="coins" href="https://platform.claude.com/docs/en/managed-agents/budgets">
    Put a hard dollar cap on a Managed Agents session.
  </Card>

  <Card title="Pricing" icon="dollar-sign" href="https://platform.claude.com/docs/en/about-claude/pricing">
    See current per-token pricing for every Claude model.
  </Card>

  <Card title="Cookbook: cost optimization on the Claude API" icon="book" href="https://platform.claude.com/cookbook/cost-optimization-cost-optimization">
    Apply these levers one at a time to a working agent in a runnable notebook, with cost per task after each step.
  </Card>

  <Card title="Webinar: Building on the Claude Platform" icon="play" href="https://www.anthropic.com/webinars/building-on-the-claude-platform-claude-fable-5-and-model-orchestration-patterns">
    Watch a walkthrough of the advisor and orchestrator patterns.
  </Card>
</CardGroup>
