---
title: Model IDs and versioning
url: https://platform.claude.com/docs/en/about-claude/models/model-ids-and-versions
description: How Claude model IDs are structured and versioned, including the dateless format introduced with the Claude 4.6 generation and what it means for stability.
---

Each Claude model ID identifies a pinned version of the model. When you use a model ID in an API request, the underlying model remains constant for the lifetime of that ID. This guarantee covers model IDs, not the convenience aliases that the Claude API accepts for some earlier models (see [Before the 4.6 generation](https://platform.claude.com/docs/en/about-claude/models/model-ids-and-versions#before-the-4-6-generation)).

## Model ID format

Claude model IDs follow a versioned naming scheme.

### The 4.6 generation and later

Starting with the Claude 4.6 generation, model IDs use a dateless format:

```text wrap
claude-{name}-{major}[-{minor}]
```

Major-version releases such as Claude Sonnet 5 and Claude Opus 5 omit the minor segment.

For example: `claude-sonnet-4-6`, `claude-sonnet-5`, `claude-opus-4-6`, `claude-opus-4-7`, `claude-opus-4-8`, and `claude-opus-5`

On Amazon Bedrock, the corresponding format is:

```text wrap
anthropic.claude-{name}-{major}[-{minor}]
```

For example: `anthropic.claude-sonnet-4-6`, `anthropic.claude-sonnet-5`, `anthropic.claude-opus-4-7`, `anthropic.claude-opus-4-8`, `anthropic.claude-opus-5`

Claude Opus 4.6 is the last Bedrock model ID to include the `-v1` suffix (`anthropic.claude-opus-4-6-v1`). Anthropic dropped the suffix starting with Claude Sonnet 4.6.

On the `bedrock-runtime` endpoint, pass an inference profile ID: the base model ID with a prefix such as `global.` or `us.`, for example `global.anthropic.claude-opus-5-5`. For each model’s prefixes, see the [API model IDs](https://platform.claude.com/docs/en/build-with-claude/claude-on-amazon-bedrock-legacy#api-model-ids) section of Claude on Amazon Bedrock (`bedrock-runtime`).

On [Claude Models on Google Cloud (Anthropic managed)](https://platform.claude.com/docs/en/build-with-claude/claude-models-on-google-cloud/anthropic-managed) and [Claude Models on Google Cloud (Google managed)](https://platform.claude.com/docs/en/build-with-claude/claude-models-on-google-cloud/google-managed), the format matches the Claude API.

### Before the 4.6 generation

Models before the 4.6 generation include a snapshot date in the ID:

```text wrap
claude-{name}-{major}-{minor}-{YYYYMMDD}
```

For example: `claude-haiku-4-5-20251001`

On the Claude API, the Claude 4.5 models also have shorter aliases, such as `claude-haiku-4-5`. Each alias points to the most recent dated snapshot for its minor version.

On Amazon Bedrock (`bedrock-runtime`), dated IDs use the format:

```text wrap
anthropic.claude-{name}-{major}-{minor}-{YYYYMMDD}-v1:0
```

For example: `anthropic.claude-haiku-4-5-20251001-v1:0`

To call these models, add an inference profile prefix, such as `global.` or `us.`, to the ID. For details, see [API model IDs](https://platform.claude.com/docs/en/build-with-claude/claude-on-amazon-bedrock-legacy#api-model-ids) on the Amazon Bedrock (`bedrock-runtime`) page.

On [Claude Models on Google Cloud (Anthropic managed)](https://platform.claude.com/docs/en/build-with-claude/claude-models-on-google-cloud/anthropic-managed#api-model-ids), the format matches the Claude API.

On Claude Models on Google Cloud (Google managed), the date is separated with `@`:

```text wrap
claude-{name}-{major}-{minor}@{YYYYMMDD}
```

For example: `claude-haiku-4-5@20251001`

[Amazon Bedrock (`bedrock-mantle`)](https://platform.claude.com/docs/en/build-with-claude/claude-in-amazon-bedrock#supported-models), [Claude Platform on AWS](https://platform.claude.com/docs/en/build-with-claude/claude-platform-on-aws#available-models), and [Microsoft Foundry](https://platform.claude.com/docs/en/build-with-claude/claude-in-microsoft-foundry#api-model-ids-and-deployments) list these models by an ID without the date. Each link opens that platform’s model table, which has the ID to use.

## Dateless IDs are pinned snapshots

A common misconception is that dateless model IDs such as `claude-sonnet-4-6` behave as evergreen pointers that route to the latest or best-performing version. That is not the case.

For the 4.6 generation and later, the dateless ID is the canonical model ID for that release. It maps to a single, fixed model snapshot. Anthropic does not update the weights or configuration of an existing model ID. When an updated version is available, it ships under a new model ID.

An ID from the 4.6 generation or later, such as `claude-sonnet-4-6`, looks like the aliases in [Before the 4.6 generation](https://platform.claude.com/docs/en/about-claude/models/model-ids-and-versions#before-the-4-6-generation). However, it is not an alias. It is the snapshot.

Every model ID, whether dated or dateless, has its own distinct deprecation and retirement schedule.

## Model weights versus serving infrastructure

Model weights are fixed for a given ID, but the serving infrastructure around the model can change over time. This infrastructure includes components such as the request router, safety classifiers, and sampling logic.

Occasionally, infrastructure updates produce minor differences in observable behavior even when the model ID and weights have not changed. If you notice unexpected behavioral differences on a previously stable model ID, an infrastructure update is the most likely cause.

## Current model IDs

For the current model IDs on every platform, see [Models overview](https://platform.claude.com/docs/en/models/overview).